---
title: Check which end customers are eligible
url: https://platform.claude.com/docs/en/manage-claude/user-profiles/check-eligibility
description: Find out which end customers meet Anthropic's eligibility criteria for zero data retention, from criteria in writing or the eligibility list.
---

Before you [offer zero data retention (ZDR)](https://platform.claude.com/docs/en/manage-claude/user-profiles/offer-zero-data-retention) to your customers (“end customers”), check which of them are eligible. End customers are eligible if they have a direct agreement with you and meet Anthropic’s eligibility criteria. This check applies to [certain models](https://platform.claude.com/docs/en/manage-claude/api-and-data-retention#model-specific-data-retention-requirements). On the models it covers, you must use standard data retention for end customers who aren’t eligible.

If Anthropic told you that your end customers apply to Anthropic directly, follow [Let end customers apply for zero data retention](https://platform.claude.com/docs/en/manage-claude/user-profiles/end-customer-applications) instead.

First, check your end customers against Anthropic’s criteria. One way is to match them against Anthropic’s eligibility list on your own systems. Then, [separate eligible traffic](https://platform.claude.com/docs/en/manage-claude/user-profiles/check-eligibility#separate-eligible-traffic) from other traffic. After you create user profiles, you also mark the eligible end customers.

Complete the steps on this page before you offer an end customer ZDR on these models. If Anthropic has given you a later date for a specific model, complete them for that model by that date instead. You might need to accept the terms before that date.

## Before you begin

You need the following:

* **[Legacy ZDR](https://platform.claude.com/docs/en/manage-claude/api-and-data-retention#zero-data-retention-zdr-scope), if you separate traffic by workspace:** If you don’t have it or aren’t sure, see [If you don’t have Legacy ZDR](https://platform.claude.com/docs/en/manage-claude/user-profiles/check-eligibility#without-legacy-zdr).
* **Accepted terms:** You get the list only after your company accepts the **Platform Zero Data Retention terms**. See [Accept the terms](https://platform.claude.com/docs/en/manage-claude/user-profiles/check-eligibility#accept-the-terms).
* **A list of your end customers:** Include the legal name and primary domain of each company.
* **A user profile for each end customer you mark:** See [Create user profiles and attribute requests](https://platform.claude.com/docs/en/manage-claude/user-profiles/attribute-requests).
* **Credentials:** On your own machine, use [CLI sign-in](https://platform.claude.com/docs/en/cli-sdks-libraries/cli/authentication). For a workload, use a [Workload Identity Federation token](https://platform.claude.com/docs/en/manage-claude/workload-identity-federation#set-up-federation) with the `workspace:developer` scope. The credential needs the [developer role or higher](https://platform.claude.com/docs/en/manage-claude/user-profiles/attribute-requests#which-role-a-credential-needs).

To have Claude Code write the code for this check, run `claude update`. Then, run this prompt in the repository that builds your requests. It doesn’t work when Claude Code runs through a cloud platform or a [Claude apps gateway](https://code.claude.com/docs/en/claude-apps-gateway) or when telemetry is off. Don’t paste end-customer names or the list into Claude Code.

Let Claude Code write the code for the eligibility check

```text
/claude-api customer-zdr-eligibility
```

### Accept the terms

Accepting the **Platform Zero Data Retention terms** too early can give ZDR to end customers who aren’t eligible. Before you accept, read [Separate eligible traffic](https://platform.claude.com/docs/en/manage-claude/user-profiles/check-eligibility#separate-eligible-traffic).

An admin of the organization that creates your user profiles accepts the terms under **Programs** in the Verification Portal. How to open the portal depends on where that organization is:

* **The Claude API:** Sign in to the [Verification Portal](https://portal.anthropic.com/programs/platform-terms) and select the organization. If you use Amazon Bedrock, [start in AWS](https://platform.claude.com/docs/en/manage-claude/user-profiles/offer-zero-data-retention?cloud=aws_bedrock#set-up-zdr) instead.
* **Claude Platform on AWS:** [Sign in to the Claude Console from AWS](https://platform.claude.com/docs/en/build-with-claude/claude-platform-on-aws#signing-in) with the **Admin** role. Then, on the [Grants or Programs](https://platform.claude.com/settings/grants) page, click **Open Verification Portal**.
* **Claude Models on Google Cloud (Anthropic managed):** [Open the Claude Console from Google Cloud](https://platform.claude.com/docs/en/build-with-claude/claude-models-on-google-cloud/anthropic-managed#using-the-claude-console). Then, on the [Grants or Programs](https://platform.claude.com/settings/grants) page, click **Open Verification Portal**.

If you offer ZDR from more than one organization, separate the traffic in all of them before you accept. Accepting in one linked organization can also turn on ZDR in the others. Accept in each unless [your organizations are linked](https://platform.claude.com/docs/en/manage-claude/user-profiles/check-eligibility#linked-organizations).

Ask your account team before you continue in these cases:

* You accepted ZDR terms earlier or have only [non-promptable offerings](https://platform.claude.com/docs/en/manage-claude/user-profiles/check-eligibility#if-your-end-users-cant-prompt-the-model). You might not need these terms.
* The portal doesn’t show the terms. On Claude Models on Google Cloud (Google managed), you might first need to [link a project](https://platform.claude.com/docs/en/manage-claude/user-profiles-verification-portal#link-an-aws-account-or-google-cloud-project) for **Customer use**. Ask which project to link and see [Keep ZDR off a Google Cloud project](https://platform.claude.com/docs/en/manage-claude/user-profiles/check-eligibility#keep-zdr-off-a-google-cloud-project).
* The portal offers to link your organization to another one. You can’t undo a link yourself.

## Check against the criteria

If Anthropic has approved your eligibility criteria in writing, apply them to each end customer. Otherwise, [get the list](https://platform.claude.com/docs/en/manage-claude/user-profiles/check-eligibility#download-the-list).

Record the criteria, the date, and the result. When you [mark end customers who meet the criteria](https://platform.claude.com/docs/en/manage-claude/user-profiles/check-eligibility#mark-each-eligible-end-customer), set the type to `policy`. For the others, [check the list](https://platform.claude.com/docs/en/manage-claude/user-profiles/check-eligibility#download-the-list) too.

End customers on the list are eligible if they have a direct agreement with you. So are others with that agreement who meet criteria that Anthropic approved in writing. Don’t start serving anyone else with ZDR.

## Get the list

Anthropic publishes the list as a series of versions. Each version is one complete CSV file with its own ID, which starts with `elst_`. The list is confidential under your Agreement with Anthropic: use it only to check eligibility, and share it only with the people who need to see it within your organization to do that work.

[Download each version with the API](https://platform.claude.com/docs/en/manage-claude/user-profiles/check-eligibility#download-with-the-api). If you can’t use the API, your account team can send you the list as a file. Ask them for the version’s ID too.

### Download the list with the API

The list requests work only on the Claude API. On a cloud platform, send them from your organization on the Claude API.

Download the list once for each version, not once for each end customer.

Getting the list takes two requests. Both need the `platform-efs-attestation-2026-11-05` beta, which the SDK and the CLI send for you.

First, [find the newest version](https://platform.claude.com/docs/en/api/beta/user_profiles/eligibility_lists/list) of the list for the `efs_edc_20261119` policy:

<CodeGroup>
  <CodeGroupItem>
    The cURL samples on this page get an access token from [CLI sign-in](https://platform.claude.com/docs/en/cli-sdks-libraries/cli/authentication). A workload, such as a server, sends its [federation token](https://platform.claude.com/docs/en/manage-claude/workload-identity-federation#authenticate-from-your-workload) in the `Authorization` header instead.

    ```bash cURL
    curl "https://api.anthropic.com/v1/user_profiles/eligibility_lists?policy=efs_edc_20261119&limit=1" \
      -H "Authorization: Bearer $(ant auth print-credentials --access-token)" \
      -H "anthropic-version: 2026-10-21" \
      -H "anthropic-beta: platform-efs-attestation-2026-11-05"
    ```
  </CodeGroupItem>

  ```bash CLI
  ant beta:user-profiles:eligibility-lists list \
    --policy efs_edc_20261119 \
    --limit 1 \
    --max-items 1
  ```

  ```python Python
  client = anthropic.Anthropic()

  page = client.beta.user_profiles.eligibility_lists.list(
      policy="efs_edc_20261119",
      limit=1,
  )

  for version in page.data:
      print(version.id, version.file.size_bytes, version.file.sha256)
  ```

  ```typescript TypeScript
  const client = new Anthropic();

  const page = await client.beta.userProfiles.eligibilityLists.list({
    policy: "efs_edc_20261119",
    limit: 1
  });

  for (const version of page.data) {
    console.log(version.id, version.file.size_bytes, version.file.sha256);
  }
  ```

  ```csharp C#
  AnthropicClient client = new();

  var page = await client.Beta.UserProfiles.EligibilityLists.List(
      new() { Policy = "efs_edc_20261119", Limit = 1 }
  );

  foreach (var version in page.Items)
  {
      Console.WriteLine($"{version.ID} {version.File.SizeBytes} {version.File.Sha256}");
  }
  ```

  ```go Go
  client := anthropic.NewClient()

  page, err := client.Beta.UserProfiles.EligibilityLists.List(
  	context.Background(),
  	anthropic.BetaUserProfileEligibilityListListParams{
  		Policy: "efs_edc_20261119",
  		Limit:  anthropic.Int(1),
  	},
  )
  if err != nil {
  	log.Fatal(err)
  }

  for _, version := range page.Data {
  	fmt.Println(version.ID, version.File.SizeBytes, version.File.Sha256)
  }
  ```

  ```java Java
  import com.anthropic.models.beta.userprofiles.eligibilitylists.EligibilityListListParams;

  void main() {
      AnthropicClient client = AnthropicOkHttpClient.fromEnv();

      var params = EligibilityListListParams.builder()
          .policy("efs_edc_20261119")
          .limit(1)
          .build();
      var page = client.beta().userProfiles().eligibilityLists().list(params);

      for (var version : page.data()) {
          IO.println(version.id() + " " + version.file().sizeBytes() + " " + version.file().sha256());
      }
  }
  ```

  ```php PHP
  $client = new Client();

  $page = $client->beta->userProfiles->eligibilityLists->list(
      policy: 'efs_edc_20261119',
      limit: 1,
  );

  foreach ($page->getItems() as $version) {
      echo "{$version->id} {$version->file->sizeBytes} {$version->file->sha256}\n";
  }
  ```

  ```ruby Ruby
  client = Anthropic::Client.new

  page = client.beta.user_profiles.eligibility_lists.list(
    policy: "efs_edc_20261119",
    limit: 1
  )

  page.data.each do |version|
    puts "#{version.id} #{version.file.size_bytes} #{version.file.sha256}"
  end
  ```

  ```rust Rust
  let client = Client::from_env()?;

  let params = EligibilityListListParams::new("efs_edc_20261119").limit(1);
  let lists = client.beta().user_profiles().eligibility_lists();
  let page = lists.list(params).await?;

  for version in page.data {
      let file = version.file;
      println!("{} {} {}", version.id, file.size_bytes, file.sha256);
  }
  ```
</CodeGroup>

The response holds the newest version:

```json
{
  "data": [
    {
      "type": "eligibility_list",
      "id": "elst_011CZkZEw1jJdr7oATSiWoB2",
      "policy": "efs_edc_20261119",
      "file": {
        "size_bytes": 8012345,
        "sha256": "9f86d081884c7d659a2feaa0c55ad015a3bf4f1b2b0b822cd15d6c15b0f00a08"
      },
      "created_at": "2026-12-01T17:00:00Z"
    }
  ],
  "next_page": null
}
```

If this request returns a 404 error, check that you accepted the terms. Also check that the credential belongs to the organization that serves your end customers. Access can take a few minutes. If the error continues, or if the `data` list is empty, ask your account team.

If your end customers [apply to Anthropic directly](https://platform.claude.com/docs/en/manage-claude/user-profiles/end-customer-applications), you don’t get the list, so the 404 error is expected.

Then, [download that version’s file](https://platform.claude.com/docs/en/api/beta/user_profiles/eligibility_lists/download) with the `id` from the response:

<CodeGroup>
  ```bash cURL
  curl -fsS https://api.anthropic.com/v1/user_profiles/eligibility_lists/elst_011CZkZEw1jJdr7oATSiWoB2/content \
    -H "Authorization: Bearer $(ant auth print-credentials --access-token)" \
    -H "anthropic-version: 2026-10-21" \
    -H "anthropic-beta: platform-efs-attestation-2026-11-05" \
    -o eligibility_list.csv
  ```

  ```bash CLI
  ant beta:user-profiles:eligibility-lists download \
    --eligibility-list-id elst_011CZkZEw1jJdr7oATSiWoB2 \
    --output eligibility_list.csv
  ```

  ```python Python
  client = anthropic.Anthropic()

  file = client.beta.user_profiles.eligibility_lists.download(
      "elst_011CZkZEw1jJdr7oATSiWoB2"
  )

  file.write_to_file("eligibility_list.csv")
  ```

  ```typescript TypeScript
  import { writeFile } from "node:fs/promises";

  const client = new Anthropic();

  const file = await client.beta.userProfiles.eligibilityLists.download(
    "elst_011CZkZEw1jJdr7oATSiWoB2"
  );

  await writeFile("eligibility_list.csv", file.body!);
  ```

  ```csharp C#
  AnthropicClient client = new();

  using var file = await client.Beta.UserProfiles.EligibilityLists.Download(
      "elst_011CZkZEw1jJdr7oATSiWoB2"
  );

  await using var source = await file.ReadAsStream();
  await using var destination = File.Create("eligibility_list.csv");
  await source.CopyToAsync(destination);
  ```

  ```go Go
  client := anthropic.NewClient()

  resp, err := client.Beta.UserProfiles.EligibilityLists.Download(
  	context.Background(),
  	"elst_011CZkZEw1jJdr7oATSiWoB2",
  	anthropic.BetaUserProfileEligibilityListDownloadParams{},
  )
  if err != nil {
  	log.Fatal(err)
  }
  defer resp.Body.Close()

  out, err := os.Create("eligibility_list.csv")
  if err != nil {
  	log.Fatal(err)
  }
  defer out.Close()

  if _, err := io.Copy(out, resp.Body); err != nil {
  	log.Fatal(err)
  }
  ```

  ```java Java
  AnthropicClient client = AnthropicOkHttpClient.fromEnv();

  try (var response = client.beta().userProfiles().eligibilityLists()
          .download("elst_011CZkZEw1jJdr7oATSiWoB2");
      var body = response.body()) {
      Files.copy(body, Path.of("eligibility_list.csv"), StandardCopyOption.REPLACE_EXISTING);
  }
  ```

  ```php PHP
  $client = new Client();

  $file = $client->beta->userProfiles->eligibilityLists->download(
      eligibilityListID: 'elst_011CZkZEw1jJdr7oATSiWoB2',
  );

  file_put_contents('eligibility_list.csv', $file);
  ```

  ```ruby Ruby
  client = Anthropic::Client.new

  file = client.beta.user_profiles.eligibility_lists.download("elst_011CZkZEw1jJdr7oATSiWoB2")

  IO.copy_stream(file, "eligibility_list.csv")
  ```

  ```rust Rust
  let client = Client::from_env()?;

  let lists = client.beta().user_profiles().eligibility_lists();
  let file = lists.download("elst_011CZkZEw1jJdr7oATSiWoB2").await?;

  file.save_to("eligibility_list.csv").await?;
  ```
</CodeGroup>

Before you use the file, check that its size and SHA-256 hash match `size_bytes` and `sha256`. If either value differs, download the whole file again.

If the download returns a 404 error, find the newest version again and use its ID. Your organization can download up to five times a minute. Beyond that, the request returns a 429 error, so wait 60 seconds.

On either request, a 403 error means that the credential lacks the [role that these requests need](https://platform.claude.com/docs/en/manage-claude/user-profiles/check-eligibility#before-you-begin). After a 503 error, try again.

## Match your end customers

The file has a header row and two columns: `legal_name` and `domains`. Semicolons separate a company’s domains, and some companies have none.

Compare the domain and legal name of each end customer with the list on your own systems. You can use your own tools or the matching script from your account team. You don’t send Anthropic the names of your end customers for this check.

| Result | Eligibility |
| ----- | ----- |
| The domain matches. | Eligible if the legal name on the list is the company that has the agreement with you. Otherwise, not eligible through the list. |
| Only the legal name matches. | Eligible after you verify that it’s the company that has the agreement with you. |
| Nothing matches. | Not eligible through the list. |

When you match end customers against the list, follow these rules:

* Use the company’s primary domain. Ignore personal email domains, such as `gmail.com`.
* Check each legal entity separately, including subsidiaries and government agencies. A match on a parent doesn’t cover related entities unless Anthropic confirms it in writing.
* Record the list version’s ID, the date, and the result for each end customer. You need the ID to [mark each eligible end customer](https://platform.claude.com/docs/en/manage-claude/user-profiles/check-eligibility#mark-each-eligible-end-customer).

A match alone doesn’t turn on ZDR. To offer ZDR to an end customer, you also [mark them as eligible](https://platform.claude.com/docs/en/manage-claude/user-profiles/check-eligibility#mark-each-eligible-end-customer) and [separate their traffic](https://platform.claude.com/docs/en/manage-claude/user-profiles/check-eligibility#separate-eligible-traffic). End customers don’t have to do anything.

For end customers who don’t match, [apply any criteria that Anthropic approved in writing](https://platform.claude.com/docs/en/manage-claude/user-profiles/check-eligibility#if-you-check-without-the-list). The list changes, so check them again [when there’s a new version](https://platform.claude.com/docs/en/manage-claude/user-profiles/check-eligibility#when-theres-a-new-version).

## Separate eligible traffic

For the models that your terms cover, split traffic into two groups:

* Send requests for **eligible end customers** through a [workspace](https://platform.claude.com/docs/en/manage-claude/workspaces) with ZDR.
* Send requests for **end customers who aren’t eligible** through a separate workspace with [30-day retention](https://platform.claude.com/docs/en/manage-claude/api-and-data-retention#enable-30-day-retention-for-a-workspace).

If an eligible end customer serves Claude to their own customers, only their internal use can get ZDR. Send their other requests through the workspace with 30-day retention.

How you separate the groups depends on the platform:

* **The Claude API, Claude Platform on AWS, and Claude Models on Google Cloud (Anthropic managed):** Use a separate workspace for each group.
* **Amazon Bedrock:** Use a separate AWS account for each group, and send your Anthropic account team each group’s account IDs.
* **Claude Models on Google Cloud (Google managed):** Use a separate Google Cloud project for each group, and send your Anthropic account team each group’s project numbers, saying which group each one serves.
* **Microsoft Foundry:** Use a separate Azure subscription for each group, with eligible end customers in one that [has Legacy ZDR](https://platform.claude.com/docs/en/manage-claude/microsoft-foundry-data-handling#legacy-zero-data-retention). Send your Anthropic account team each group’s subscription IDs.

Keep your own usage in a third workspace, account, project, or subscription. If you plan to adopt [Enterprise Frontier Safeguards](https://platform.claude.com/docs/en/manage-claude/enterprise-frontier-safeguards/overview), use a [separate organization](https://support.claude.com/en/articles/9796807-create-and-manage-workspaces-in-the-claude-console#h_816b6c2559) for your own usage instead, so you move your traffic only once. Plan that organization’s setup with your account team before you create it, because a new organization might start without Legacy ZDR.

With [Legacy ZDR](https://platform.claude.com/docs/en/manage-claude/api-and-data-retention#zero-data-retention-zdr-scope), accepting the terms in the Verification Portal gives your workspaces access with ZDR to the models that your terms cover.

<Warning>
  When access is on, it covers every workspace without 30-day retention in the organization that serves your end customers, including the Default Workspace. So set up the workspace for end customers who aren’t eligible before you send their requests to these models.
</Warning>

On any cloud platform, contact your Anthropic account team before you accept the terms, because they might need to set up access first. Until they confirm that ZDR is on there, don’t rely on it or move eligible traffic to that platform.

On Amazon Bedrock, Claude Models on Google Cloud (Google managed), and Microsoft Foundry, ZDR can cover the whole account, project, or subscription. It can turn on any time after you accept the terms. If end customers who aren’t eligible already use these models there, move their traffic before you accept or right away if you already accepted. For a model with a later date from Anthropic, you can move that model’s traffic by that date instead. On Amazon Bedrock, you might also have to opt in at AWS after you accept (see [Set up ZDR for your end customers](https://platform.claude.com/docs/en/manage-claude/user-profiles/offer-zero-data-retention?cloud=aws_bedrock#set-up-zdr)).

### Keep ZDR off a Google Cloud project

On Claude Models on Google Cloud (Google managed), ZDR can cover every project that’s linked to your company, including projects that you or Anthropic link after you accept the terms. ZDR might also reach models that your terms don’t cover, and a project’s data retention setting in Google Cloud might not prevent it. You can’t undo ZDR there, and your account team might not be able to either.

So, use a new project for requests that shouldn’t get ZDR, such as when end customers who aren’t eligible use the models that your terms cover. Set it up to meet the [30-day data retention requirement](https://platform.claude.com/docs/en/manage-claude/api-and-data-retention#model-specific-data-retention-requirements) of the models that it uses. Ask your Anthropic account team to keep ZDR off that project, and don’t [link it in the Verification Portal](https://platform.claude.com/docs/en/manage-claude/user-profiles-verification-portal#link-an-aws-account-or-google-cloud-project) until they confirm.

Before you accept the terms, you can instead ask your account team to keep ZDR off a linked project that these requests use. The whole project then has to meet the same retention requirement. Wait for their confirmation before you accept.

### Set up the workspaces

To set up the workspaces on the Claude API, Claude Platform on AWS, and Claude Models on Google Cloud (Anthropic managed), follow these steps:

<Steps>
  <Step title="Create the workspaces">
    Have an organization admin [create a workspace](https://platform.claude.com/docs/en/manage-claude/workspaces#create-a-workspace) for each group of traffic. Don’t use the Default Workspace for either group. On the Claude API, every user whose organization role allows API access can use the Default Workspace.

    A new workspace doesn’t copy other workspaces’ settings. Before you use it, check its [spend and rate limits](https://platform.claude.com/docs/en/manage-claude/workspaces#setting-workspace-limits) and, if you use US-only inference, its [data residency settings](https://platform.claude.com/docs/en/manage-claude/data-residency#workspace-level-restrictions). If you signed ZDR terms outside the portal, ask your account team before you send traffic through a new workspace.
  </Step>

  <Step title="Turn on 30-day retention">
    <Warning>
      If your [Business Associate Agreement (BAA)](https://support.claude.com/en/articles/15455031) covers protected health information (PHI) only when you use ZDR, don’t send PHI through a workspace with 30-day retention.
    </Warning>

    Have an organization admin [turn on 30-day retention](https://platform.claude.com/docs/en/manage-claude/api-and-data-retention#enable-30-day-retention-for-a-workspace) for the workspace for end customers who aren’t eligible.

    To use PHI with a model that [requires 30-day retention](https://platform.claude.com/docs/en/manage-claude/api-and-data-retention#model-specific-data-retention-requirements), ask your account team about a separate [HIPAA-ready organization](https://platform.claude.com/docs/en/manage-claude/api-and-data-retention#hipaa-readiness). Don’t send PHI until they confirm it’s ready.
  </Step>

  <Step title="Set up workloads">
    On the Claude API, give your workloads a credential for each workspace they use, such as a [service account’s federated token](https://platform.claude.com/docs/en/manage-claude/workload-identity-federation#service-accounts). On Claude Models on Google Cloud (Anthropic managed) and Claude Platform on AWS, [each request names its workspace](https://platform.claude.com/docs/en/manage-claude/workspaces#access-on-cloud-platforms) instead.

    If a workload serves more than one group, have it choose each request’s workspace from your eligibility results. A workload that changes workspaces can’t reach some resources from its old one, so check [which resources are scoped to a workspace](https://platform.claude.com/docs/en/manage-claude/workspaces#api-keys-and-resource-scoping).
  </Step>

  <Step title="Test each workspace">
    On the Claude API, send one request through each workspace. Until access is on, use a model that doesn’t [require data retention](https://platform.claude.com/docs/en/manage-claude/api-and-data-retention#model-specific-data-retention-requirements). Check that the [`anthropic-workspace-id` response header](https://platform.claude.com/docs/en/manage-claude/workspaces#identify-the-workspace-behind-an-api-response) matches the workspace’s ID.
  </Step>
</Steps>

### Check that access is on

Before you move eligible traffic, check your setup. On Amazon Bedrock, Claude Models on Google Cloud (Google managed), and Microsoft Foundry, your Anthropic account team confirms that access is on. On the other platforms, confirm the retention settings and send a test request:

<Steps>
  <Step title="Confirm the retention settings">
    Have an organization admin open the [Data retention](https://platform.claude.com/data-controls/retention) page in the Claude Console. If the page has a dropdown menu at the top, select each workspace there.

    Confirm that the workspace for end customers who aren’t eligible has standard (30-day) data retention and that the one for eligible end customers doesn’t. A wrong setting doesn’t return an error.
  </Step>

  <Step title="Send a test request">
    Send one request through the workspace for eligible end customers to a model that your terms cover. Until access is on, the request returns a `404` or the `400` error in [Model-specific data retention requirements](https://platform.claude.com/docs/en/manage-claude/api-and-data-retention#model-specific-data-retention-requirements). Don’t turn on 30-day retention in that workspace to clear the error.
  </Step>
</Steps>

If the error continues or that workspace has standard data retention, contact your account team.

When access is on, [mark eligible end customers](https://platform.claude.com/docs/en/manage-claude/user-profiles/check-eligibility#mark-each-eligible-end-customer) and then move their traffic to the workspace with ZDR. Don’t tell end customers that ZDR applies until access is on and you’ve recorded that they’re eligible, marked them, and moved their traffic.

## Mark each eligible end customer

To offer ZDR to an end customer, mark them as eligible on their user profile. A mark covers only the end customer you checked, so don’t reuse their user profile for anyone else.

By marking end customers, you tell Anthropic that you established their eligibility as your terms require. If your terms require records, you also tell Anthropic that you hold them, and Anthropic might audit them.

[Update the user profile](https://platform.claude.com/docs/en/api/beta/user_profiles/update) with `POST /v1/user_profiles/{id}`. In `policy_attestations`, set `efs_edc_20261119` to `{"type": "list", "eligibility_list_id": "elst_..."}`, with the ID of the version you matched against. Other keys in `policy_attestations` stay as they are.

For an end customer who meets criteria that Anthropic approved in writing, set `efs_edc_20261119` to `{"type": "policy"}` instead.

In the sample, replace both IDs with your own. In the `anthropic-beta` header, send the `platform-efs-attestation-2026-11-05` beta and no beta whose name starts with `user-profiles-`. In the SDK and the CLI, call the beta method and pass the beta yourself:

<CodeGroup>
  ```bash cURL
  curl https://api.anthropic.com/v1/user_profiles/uprof_011CZkZCu8hGbp5mYRQgUmz9 \
    -H "Authorization: Bearer $(ant auth print-credentials --access-token)" \
    -H "anthropic-version: 2026-10-21" \
    -H "anthropic-beta: platform-efs-attestation-2026-11-05" \
    -H "content-type: application/json" \
    -d '{
      "policy_attestations": {
        "efs_edc_20261119": {
          "type": "list",
          "eligibility_list_id": "elst_011CZkZEw1jJdr7oATSiWoB2"
        }
      }
    }'
  ```

  ```bash CLI
  ant beta:user-profiles update \
    --user-profile-id uprof_011CZkZCu8hGbp5mYRQgUmz9 \
    --beta platform-efs-attestation-2026-11-05 <<YAML
  policy_attestations:
    efs_edc_20261119:
      type: list
      eligibility_list_id: elst_011CZkZEw1jJdr7oATSiWoB2
  YAML
  ```

  ```python Python
  client = anthropic.Anthropic()

  profile = client.beta.user_profiles.update(
      "uprof_011CZkZCu8hGbp5mYRQgUmz9",
      policy_attestations={
          "efs_edc_20261119": {
              "type": "list",
              "eligibility_list_id": "elst_011CZkZEw1jJdr7oATSiWoB2",
          },
      },
      betas=["platform-efs-attestation-2026-11-05"],
  )

  print(profile.policy_attestations)
  ```

  ```typescript TypeScript
  const client = new Anthropic();

  const profile = await client.beta.userProfiles.update("uprof_011CZkZCu8hGbp5mYRQgUmz9", {
    policy_attestations: {
      efs_edc_20261119: {
        type: "list",
        eligibility_list_id: "elst_011CZkZEw1jJdr7oATSiWoB2"
      }
    },
    betas: ["platform-efs-attestation-2026-11-05"]
  });

  console.log(profile.policy_attestations);
  ```

  ```csharp C#
  using Anthropic.Models.Beta.UserProfiles;

  AnthropicClient client = new();

  var profile = await client.Beta.UserProfiles.Update(
      "uprof_011CZkZCu8hGbp5mYRQgUmz9",
      new()
      {
          PolicyAttestations = new Dictionary<string, BetaUserProfilePolicyAttestationParams?>
          {
              ["efs_edc_20261119"] = new BetaUserProfilePolicyAttestationListMatch(
                  "elst_011CZkZEw1jJdr7oATSiWoB2"
              ),
          },
          Betas = ["platform-efs-attestation-2026-11-05"],
      }
  );

  Console.WriteLine(profile.PolicyAttestations["efs_edc_20261119"]);
  ```

  ```go Go
  client := anthropic.NewClient()

  profile, err := client.Beta.UserProfiles.Update(
  	context.Background(),
  	"uprof_011CZkZCu8hGbp5mYRQgUmz9",
  	anthropic.BetaUserProfileUpdateParams{
  		PolicyAttestations: map[string]anthropic.BetaUserProfilePolicyAttestationParamsUnion{
  			"efs_edc_20261119": anthropic.BetaUserProfilePolicyAttestationParamsOfList(
  				"elst_011CZkZEw1jJdr7oATSiWoB2",
  			),
  		},
  		Betas: []anthropic.AnthropicBeta{"platform-efs-attestation-2026-11-05"},
  	},
  )
  if err != nil {
  	log.Fatal(err)
  }

  fmt.Println(profile.PolicyAttestations["efs_edc_20261119"].RawJSON())
  ```

  ```java Java
  import com.anthropic.core.JsonValue;
  import com.anthropic.models.beta.userprofiles.UserProfileUpdateParams;

  void main() {
      AnthropicClient client = AnthropicOkHttpClient.fromEnv();

      var attestations = UserProfileUpdateParams.PolicyAttestations.builder()
          .putAdditionalProperty("efs_edc_20261119", JsonValue.from(Map.of(
              "type", "list",
              "eligibility_list_id", "elst_011CZkZEw1jJdr7oATSiWoB2")))
          .build();
      var params = UserProfileUpdateParams.builder()
          .policyAttestations(attestations)
          .addBeta("platform-efs-attestation-2026-11-05")
          .build();
      var profile = client.beta().userProfiles().update("uprof_011CZkZCu8hGbp5mYRQgUmz9", params);

      IO.println(profile.policyAttestations());
  }
  ```

  ```php PHP
  use Anthropic\Beta\UserProfiles\BetaUserProfilePolicyAttestationListMatch;

  $client = new Client();

  $profile = $client->beta->userProfiles->update(
      userProfileID: 'uprof_011CZkZCu8hGbp5mYRQgUmz9',
      policyAttestations: [
          'efs_edc_20261119' => BetaUserProfilePolicyAttestationListMatch::with(
              eligibilityListID: 'elst_011CZkZEw1jJdr7oATSiWoB2',
          ),
      ],
      betas: ['platform-efs-attestation-2026-11-05'],
  );

  echo json_encode($profile->policyAttestations, JSON_PRETTY_PRINT), PHP_EOL;
  ```

  ```ruby Ruby
  client = Anthropic::Client.new

  profile = client.beta.user_profiles.update(
    "uprof_011CZkZCu8hGbp5mYRQgUmz9",
    policy_attestations: {
      efs_edc_20261119: {
        type: :list,
        eligibility_list_id: "elst_011CZkZEw1jJdr7oATSiWoB2"
      }
    },
    betas: ["platform-efs-attestation-2026-11-05"]
  )

  puts profile.policy_attestations
  ```

  ```rust Rust
  use anthropic::{
      Client,
      types::beta::{
          AnthropicBeta,
          user_profiles::{BetaUserProfilePolicyAttestationParams, UserProfileUpdateParams},
      },
  };

  #[tokio::main]
  async fn main() -> anthropic::Result<()> {
      let client = Client::from_env()?;

      let attestation = BetaUserProfilePolicyAttestationParams::list("elst_011CZkZEw1jJdr7oATSiWoB2");
      let params = UserProfileUpdateParams::new("uprof_011CZkZCu8hGbp5mYRQgUmz9")
          .policy_attestations([("efs_edc_20261119", attestation)])
          .add_beta(AnthropicBeta::PlatformEfsAttestation2026_11_05);
      let profile = client.beta().user_profiles().update(params).await?;

      println!("{:#?}", profile.policy_attestations);
      Ok(())
  }
  ```
</CodeGroup>

The response shows the mark in `policy_attestations`. To read it later, retrieve the user profile with the same beta header.

Then, [send the user profile’s ID](https://platform.claude.com/docs/en/manage-claude/user-profiles/attribute-requests#attribute-each-request) on each request for this end customer.

If the update fails, check the status:

| Status | What it means |
| ----- | ----- |
| `400` | The beta header is missing. |
| `400` | The `elst_` ID isn’t a published version, or it’s a [retired version](https://platform.claude.com/docs/en/manage-claude/user-profiles/check-eligibility#when-theres-a-new-version). |
| `400` | Your organization doesn’t have access to the list. |
| `400` | You sent the `policy` value, but your organization has to name a list version. |
| `403` | The credential lacks the [role it needs](https://platform.claude.com/docs/en/manage-claude/user-profiles/attribute-requests#which-role-a-credential-needs). |
| `403` | Your organization can’t mark end customers. Check the same things as for a [404 error on the list](https://platform.claude.com/docs/en/manage-claude/user-profiles/check-eligibility#download-with-the-api). |
| `503` | Anthropic couldn’t check your access. Try again. |

## Rules and special cases

### If you don’t have Legacy ZDR

To see whether you have Legacy ZDR, check a new workspace’s setting on the [Data retention](https://platform.claude.com/data-controls/retention) page. Without Legacy ZDR, your workspaces have standard data retention, which accepting the terms alone doesn’t change. Ask your account team about getting Legacy ZDR before you separate traffic.

### If your organizations are linked

For organizations that are linked in the portal, accept the terms once in one that’s on the Claude API. That covers every linked organization that isn’t [HIPAA-ready](https://platform.claude.com/docs/en/manage-claude/api-and-data-retention#hipaa-readiness) and is set to [**Customer use**](https://platform.claude.com/docs/en/manage-claude/enterprise-frontier-safeguards/setup-console#accept-the-terms-steps). For an organization on a cloud platform, ask your account team to check that setting.

The person who accepts must be an admin of each linked organization, except those on Claude Platform on AWS, Claude Models on Google Cloud (Anthropic managed), or Microsoft Foundry.

### If your end users can’t direct or prompt the model

End users are the people outside your company who use your product or service. If they can’t direct or prompt the model, [classify each offering](https://platform.claude.com/docs/en/manage-claude/user-profiles/promptable-offerings#classify-an-offering) in your product. If your account team confirms that you have only non-promptable offerings, you don’t need the Platform Zero Data Retention terms for those offerings. Also, ask your account team how this check applies, how to separate traffic, and how many user profiles you need.

### When there’s a new version

Anthropic can add companies to the list and remove them, and each change is a new version. To find out whether there is one, repeat the first request in [Download the list with the API](https://platform.claude.com/docs/en/manage-claude/user-profiles/check-eligibility#download-with-the-api). Then, compare the ID with the one you hold. When the ID changes, download the new file and use it for end customers you haven’t marked yet.

Anthropic can also retire a version. If you send a retired version’s ID to mark an end customer, the request returns a `400` error. Match the end customer against the newest version and mark them with that version’s ID.

A new or retired version doesn’t change the marks you already made, so you don’t need to send them again. An end customer who was eligible when you first served them with ZDR stays eligible, even if they come off the list. That holds unless Anthropic tells you otherwise. For Claude Opus 5.6, an end customer must be eligible when you first serve them with ZDR on or after February 1, 2027.

To end ZDR for an end customer, stop sending their requests with ZDR. [Remove their mark](https://platform.claude.com/docs/en/manage-claude/user-profiles/check-eligibility#remove-a-mark) only if they don’t also [have Enterprise Frontier Safeguards through you](https://platform.claude.com/docs/en/manage-claude/enterprise-frontier-safeguards/platforms-eligibility-rules#customers-with-zdr).

### If you replace a user profile

An end customer’s user profile shouldn’t change. If you need to change it, don’t change it more than once in any 30-day period. [Mark the new user profile](https://platform.claude.com/docs/en/manage-claude/user-profiles/check-eligibility#mark-each-eligible-end-customer) before you send its ID.

### If you need to remove a mark

First, stop sending that end customer’s requests with ZDR. Removing the mark doesn’t do this for you. Then, update the user profile with the same beta that you used to [mark the end customer](https://platform.claude.com/docs/en/manage-claude/user-profiles/check-eligibility#mark-each-eligible-end-customer), and set `efs_edc_20261119` to `null`:

<CodeGroup>
  ```bash cURL
  curl https://api.anthropic.com/v1/user_profiles/uprof_011CZkZCu8hGbp5mYRQgUmz9 \
    -H "Authorization: Bearer $(ant auth print-credentials --access-token)" \
    -H "anthropic-version: 2026-10-21" \
    -H "anthropic-beta: platform-efs-attestation-2026-11-05" \
    -H "content-type: application/json" \
    -d '{
      "policy_attestations": {
        "efs_edc_20261119": null
      }
    }'
  ```

  ```bash CLI
  ant beta:user-profiles update \
    --user-profile-id uprof_011CZkZCu8hGbp5mYRQgUmz9 \
    --beta platform-efs-attestation-2026-11-05 <<YAML
  policy_attestations:
    efs_edc_20261119: null
  YAML
  ```

  ```python Python
  client = anthropic.Anthropic()

  profile = client.beta.user_profiles.update(
      "uprof_011CZkZCu8hGbp5mYRQgUmz9",
      policy_attestations={"efs_edc_20261119": None},
      betas=["platform-efs-attestation-2026-11-05"],
  )

  print(profile.policy_attestations)
  ```

  ```typescript TypeScript
  const client = new Anthropic();

  const profile = await client.beta.userProfiles.update("uprof_011CZkZCu8hGbp5mYRQgUmz9", {
    policy_attestations: { efs_edc_20261119: null },
    betas: ["platform-efs-attestation-2026-11-05"]
  });

  console.log(profile.policy_attestations);
  ```

  ```csharp C#
  using System.Text.Json;
  using Anthropic.Models.Beta.UserProfiles;

  AnthropicClient client = new();

  var profile = await client.Beta.UserProfiles.Update(
      "uprof_011CZkZCu8hGbp5mYRQgUmz9",
      new()
      {
          PolicyAttestations = new Dictionary<string, BetaUserProfilePolicyAttestationParams?>
          {
              ["efs_edc_20261119"] = null,
          },
          Betas = ["platform-efs-attestation-2026-11-05"],
      }
  );

  Console.WriteLine(JsonSerializer.Serialize(profile.PolicyAttestations));
  ```

  ```go Go
  client := anthropic.NewClient()

  profile, err := client.Beta.UserProfiles.Update(
  	context.Background(),
  	"uprof_011CZkZCu8hGbp5mYRQgUmz9",
  	anthropic.BetaUserProfileUpdateParams{
  		PolicyAttestations: map[string]anthropic.BetaUserProfilePolicyAttestationParamsUnion{
  			"efs_edc_20261119": param.NullStruct[anthropic.BetaUserProfilePolicyAttestationParamsUnion](),
  		},
  		Betas: []anthropic.AnthropicBeta{"platform-efs-attestation-2026-11-05"},
  	},
  )
  if err != nil {
  	log.Fatal(err)
  }

  fmt.Println(profile.JSON.PolicyAttestations.Raw())
  ```

  ```java Java
  import com.anthropic.core.JsonNull;
  import com.anthropic.models.beta.userprofiles.UserProfileUpdateParams;

  void main() {
      AnthropicClient client = AnthropicOkHttpClient.fromEnv();

      var attestations = UserProfileUpdateParams.PolicyAttestations.builder()
          .putAdditionalProperty("efs_edc_20261119", JsonNull.of())
          .build();
      var params = UserProfileUpdateParams.builder()
          .policyAttestations(attestations)
          .addBeta("platform-efs-attestation-2026-11-05")
          .build();
      var profile = client.beta().userProfiles().update("uprof_011CZkZCu8hGbp5mYRQgUmz9", params);

      IO.println(profile.policyAttestations());
  }
  ```

  ```php PHP
  $client = new Client();

  $profile = $client->beta->userProfiles->update(
      userProfileID: 'uprof_011CZkZCu8hGbp5mYRQgUmz9',
      policyAttestations: ['efs_edc_20261119' => null],
      betas: ['platform-efs-attestation-2026-11-05'],
  );

  echo json_encode($profile->policyAttestations, JSON_PRETTY_PRINT), PHP_EOL;
  ```

  ```ruby Ruby
  client = Anthropic::Client.new

  profile = client.beta.user_profiles.update(
    "uprof_011CZkZCu8hGbp5mYRQgUmz9",
    policy_attestations: {
      efs_edc_20261119: nil
    },
    betas: ["platform-efs-attestation-2026-11-05"]
  )

  puts profile.policy_attestations
  ```

  ```rust Rust
  use anthropic::{
      Client,
      types::beta::{AnthropicBeta, user_profiles::UserProfileUpdateParams},
  };

  #[tokio::main]
  async fn main() -> anthropic::Result<()> {
      let client = Client::from_env()?;

      let params = UserProfileUpdateParams::new("uprof_011CZkZCu8hGbp5mYRQgUmz9")
          .policy_attestations([("efs_edc_20261119", None)])
          .add_beta(AnthropicBeta::PlatformEfsAttestation2026_11_05);
      let profile = client.beta().user_profiles().update(params).await?;

      println!("{:#?}", profile.policy_attestations);
      Ok(())
  }
  ```
</CodeGroup>

The response no longer shows `efs_edc_20261119` in `policy_attestations`.