---
title: Create user profiles and attribute requests
url: https://platform.claude.com/docs/en/manage-claude/user-profiles/attribute-requests
description: Create a user profile for each end customer and send its ID on every request for them. A safety restriction or ban can then apply to that one user profile.
---

User profiles let Anthropic tell each end customer’s API traffic apart from your own usage and from your other end customers’ traffic. That way, a safety enforcement action, such as a restriction or a ban, can apply to one user profile instead of your whole organization. You don’t need to give Anthropic identifying information about an end customer to create or use a user profile. If you aren’t sure that you need user profiles, see [How user profiles work](https://platform.claude.com/docs/en/manage-claude/user-profiles/how-user-profiles-work).

In the code that serves your end customers, you create a user profile for each one with `POST /v1/user_profiles`. You keep the opaque `uprof_` ID it returns and send it on every request you make for them. Then, you check that their requests carry it.

If you use Claude through a cloud platform, that platform determines which organization holds your user profiles and how you send their IDs. Read [Use user profiles on a cloud platform](https://platform.claude.com/docs/en/manage-claude/user-profiles/platforms) before you create your first user profile.

Instead of writing the code yourself, you can use the `user-profiles` subcommand of the [Claude API skill](https://platform.claude.com/docs/en/agents-and-tools/agent-skills/claude-api-skill) bundled with Claude Code. It edits your code after you approve its plan and asks before it sends API requests to test the changes. Have an engineer review the new code. That code doesn’t send IDs until you turn on the setting that the subcommand names in its final report.

When you have what [Before you begin](https://platform.claude.com/docs/en/manage-claude/user-profiles/attribute-requests#before-you-begin) lists, run `claude update`. Then, run the subcommand in Claude Code in the repository that builds your requests:

Let Claude Code add user profiles to your code

```text
/claude-api user-profiles
```

## Before you begin

You need the following:

* **An organization for end-customer traffic:** You create user profiles in the organization that serves your end customers. To find out whether your own usage needs an organization of its own, ask your account team or, if you don’t have one, [Anthropic support](https://support.claude.com/en/articles/9015913-how-to-get-support).
* **Credentials to create and manage user profiles:** Use an access token for that organization with the `workspace:developer` scope, for example from [Workload Identity Federation](https://platform.claude.com/docs/en/manage-claude/workload-identity-federation). The credential also needs the [developer role or higher](https://platform.claude.com/docs/en/manage-claude/user-profiles/attribute-requests#which-role-a-credential-needs). You don’t need an Admin API key.
* **Credentials to send user profile IDs:** Any credential from that organization that can call the Messages API works.

## Decide who gets a user profile

Each end customer gets one user profile, so a company gets a single one rather than one for each person in it. Send its ID on every request you make for anyone at the company. To let Anthropic also tell apart requests from different people at one company, see [Identify one person within a company](https://platform.claude.com/docs/en/manage-claude/user-profiles/attribute-requests#identify-individual-users-within-a-company).

The `access_type` you set depends on whether the end customer uses your product or buys API access from you, such as through your gateway:

| The end customer | `access_type` |
| ----- | ----- |
| Uses your product | `application` (the default, set when you leave `access_type` out) |
| Is a company that buys API access from you | `passthrough` (not the default, so you have to send it) |

Your own usage doesn’t need a user profile.

Don’t create a user profile for a workspace. A user profile belongs to your whole organization, so its ID works on requests through any workspace in the organization. The exception is a [workspace that has a different user profile attached](https://platform.claude.com/docs/en/manage-claude/user-profiles/attribute-requests#if-a-workspace-has-a-profile-attached). You can’t replace or remove that attachment.

## Create a user profile for each end customer

Create one user profile for each end customer before the first request that you send with its ID. Onboarding is a common place to do it. Because `POST /v1/user_profiles` isn’t idempotent, every call creates a new user profile, even when `reference_id` (your own ID for the end customer) matches an existing one. Store the ID it returns and reuse it.

If you already have end customers without user profiles, see [Register an existing customer base](https://platform.claude.com/docs/en/manage-claude/user-profiles/attribute-requests#register-existing-end-customers).

### Details that a user profile can hold

Every field is optional, except that an end customer who buys API access from you needs `access_type` set to `passthrough`. Besides `access_type`, you can send `name`, `metadata`, and these fields in `external_user_details`: `entity_type`, `country`, `reference_id`, `onboarded_at`, `account_status`, `name_hash`, and `email_hash`. For each field’s type, format, and length limit, see the [Create a user profile](https://platform.claude.com/docs/en/api/user_profiles/create) reference.

Follow these rules as you fill them in:

* **Names:** If you send `name`, use the end customer’s real-world name. For a company, that’s its legal name, if you know it.
* **Names you can’t share:** Leave out `name` and send `external_user_details.name_hash` instead.
* **Email addresses:** Send `external_user_details.email_hash`, because a user profile has no field for the address itself.
* **Hashes:** Compute the hashes yourself with a function you choose. They let Anthropic see which of your user profiles share a name or email address. Because only values computed the same way match, use the same function for every user profile and handle case and whitespace the same way.
* **Country:** `country` is the end customer’s country, not yours.
* **Your own ID:** `reference_id` takes your own stable identifier for the end customer, and it doesn’t have to be unique.
* **Health information:** Don’t include protected health information (PHI) in a user profile, because the user profiles API [isn’t a HIPAA-eligible service](https://platform.claude.com/docs/en/manage-claude/api-and-data-retention#feature-eligibility).

For more, see [What a user profile contains and how Anthropic uses it](https://platform.claude.com/docs/en/manage-claude/user-profiles/how-user-profiles-work#what-a-profile-contains-and-how-anthropic-uses-it).

<Warning>
  If you don’t know a value, leave it out instead of sending a placeholder. You can replace a value in `external_user_details` later, but you can’t clear it.
</Warning>

### Send the create request

This example creates a user profile for a company that buys API access from you, so it sets `access_type` to `passthrough`. For an `application` user profile, leave `access_type` out.

<CodeGroup>
  <CodeGroupItem>
    This sample and others like it on this page send an access token from `ANTHROPIC_AUTH_TOKEN`, such as a [Workload Identity Federation token](https://platform.claude.com/docs/en/manage-claude/workload-identity-federation#authenticate-from-your-workload). Set that variable only in the shell where you run them. The SDK and the CLI also read it, and it takes precedence over federation environment variables and federation profiles.

    ```bash cURL
    curl https://api.anthropic.com/v1/user_profiles \
      -H "Authorization: Bearer $ANTHROPIC_AUTH_TOKEN" \
      -H "anthropic-version: 2026-10-21" \
      -H "content-type: application/json" \
      -d '{
        "access_type": "passthrough",
        "external_user_details": {
          "reference_id": "cust-8f2a1c",
          "country": "US"
        }
      }'
    ```
  </CodeGroupItem>

  ```bash CLI
  ant user-profiles create \
    --access-type passthrough \
    --external-user-details '{reference_id: cust-8f2a1c, country: US}'
  ```

  ```python Python
  client = anthropic.Anthropic()

  profile = client.user_profiles.create(
      access_type="passthrough",
      external_user_details={"reference_id": "cust-8f2a1c", "country": "US"},
  )

  print(profile.id)
  ```

  ```typescript TypeScript
  const client = new Anthropic();

  const profile = await client.userProfiles.create({
    access_type: "passthrough",
    external_user_details: { reference_id: "cust-8f2a1c", country: "US" }
  });

  console.log(profile.id);
  ```

  ```csharp C#
  AnthropicClient client = new();

  var profile = await client.UserProfiles.Create(new()
  {
      AccessType = UserProfileAccessType.Passthrough,
      ExternalUserDetails = new()
      {
          ReferenceID = "cust-8f2a1c",
          Country = "US"
      }
  });

  Console.WriteLine(profile.ID);
  ```

  ```go Go
  client := anthropic.NewClient()

  profile, err := client.UserProfiles.New(context.Background(), anthropic.UserProfileNewParams{
  	AccessType: anthropic.UserProfileAccessTypePassthrough,
  	ExternalUserDetails: anthropic.UserProfileExternalUserDetailsParams{
  		ReferenceID: anthropic.String("cust-8f2a1c"),
  		Country:     anthropic.String("US"),
  	},
  })
  if err != nil {
  	log.Fatal(err)
  }

  fmt.Println(profile.ID)
  ```

  ```java Java
  import com.anthropic.models.userprofiles.UserProfileAccessType;
  import com.anthropic.models.userprofiles.UserProfileCreateParams;
  import com.anthropic.models.userprofiles.UserProfileExternalUserDetailsParams;

  void main() {
      AnthropicClient client = AnthropicOkHttpClient.fromEnv();

      var params = UserProfileCreateParams.builder()
          .accessType(UserProfileAccessType.PASSTHROUGH)
          .externalUserDetails(UserProfileExternalUserDetailsParams.builder()
              .referenceId("cust-8f2a1c")
              .country("US")
              .build())
          .build();
      var profile = client.userProfiles().create(params);

      IO.println(profile.id());
      // ...
  }
  ```

  ```php PHP
  $client = new Client();

  $profile = $client->userProfiles->create(
      accessType: 'passthrough',
      externalUserDetails: ['referenceID' => 'cust-8f2a1c', 'country' => 'US'],
  );

  echo $profile->id, PHP_EOL;
  ```

  ```ruby Ruby
  client = Anthropic::Client.new

  profile = client.user_profiles.create(
    access_type: :passthrough,
    external_user_details: { reference_id: "cust-8f2a1c", country: "US" }
  )

  puts profile.id
  ```

  ```rust Rust
  let client = Client::from_env()?;

  let details = UserProfileExternalUserDetailsParams::new()
      .reference_id("cust-8f2a1c")
      .country("US");
  let params = UserProfileCreateParams::new()
      .access_type(UserProfileAccessType::Passthrough)
      .external_user_details(details);
  let profile = client.user_profiles().create(params).await?;

  println!("{}", profile.id);
  ```
</CodeGroup>

You get the new user profile back, abridged here:

```json
{
  "type": "user_profile",
  "id": "uprof_011CZkZCu8hGbp5mYRQgUmz9",
  "name": null,
  "access_type": "passthrough",
  "external_user_details": {
    "reference_id": "cust-8f2a1c",
    "onboarded_at": null,
    "account_status": null,
    "entity_type": null,
    "country": "US",
    "name_hash": null,
    "email_hash": null
  },
  "metadata": {},
  "programs": {
    "cyber": null
  },
  "enforcement_status": "unrestricted",
  "enforcement_actions": [],
  "created_at": "2026-03-15T10:00:00Z",
  "updated_at": "2026-03-15T10:00:00Z"
}
```

Store the `id` on your customer record and have your service instances read it from there, rather than each creating its own user profile.

Anthropic sets the following fields itself, so leave them out of your request:

* `programs`: The end customer’s status in each Anthropic program that the API reports, such as the Cyber Verification Program. Attribution doesn’t use this field. For what its values mean, see a [user profile’s program statuses](https://platform.claude.com/docs/en/manage-claude/user-profiles-verification-portal#after-the-end-customer-links-the-profile).
* `enforcement_status` and `enforcement_actions`: Restrictions or bans that Anthropic has open on the user profile. See [Check whether Anthropic has restricted or banned a user profile](https://platform.claude.com/docs/en/manage-claude/user-profiles/manage-profiles#check-whether-anthropic-has-restricted-or-banned-a-profile).

### Register an existing customer base

An organization can hold any number of user profiles, but creating them is rate limited. If you go over the limit, the API returns a `429` error with a `retry-after` header. Before you register an existing customer base in bulk, contact your Anthropic account team, who can raise the limit for it.

## Attribute each request

Send the user profile’s `uprof_` ID, not your own ID for the end customer, in the `anthropic-user-profile-id` header on every request you make for them. The SDK and the [`ant` CLI](https://platform.claude.com/docs/en/cli-sdks-libraries/cli/quickstart) add the header for you when you set `user_profile_id` (java: `.userProfileId()`; php: `userProfileID`; csharp, go: `UserProfileID`; cli: `--user-profile-id`).

Take the ID from your own record of the signed-in end customer, never from a value their client sends. Otherwise, one end customer could send requests under another’s user profile. Set the ID in one shared place, such as your gateway or API client wrapper.

<CodeGroup>
  ```bash cURL
  curl https://api.anthropic.com/v1/messages \
    -H "Authorization: Bearer $ANTHROPIC_AUTH_TOKEN" \
    -H "anthropic-version: 2026-10-21" \
    -H "anthropic-user-profile-id: $PROFILE_ID" \
    -H "content-type: application/json" \
    -d '{
      "model": "claude-opus-5-6",
      "max_tokens": 1024,
      "messages": [
        {"role": "user", "content": "Hello, Claude"}
      ]
    }'
  ```

  ```bash CLI
  ant messages create \
    --model claude-opus-5-6 \
    --max-tokens 1024 \
    --message '{role: user, content: "Hello, Claude"}' \
    --user-profile-id "$PROFILE_ID"
  ```

  ```python Python
  client = anthropic.Anthropic()

  message = client.messages.create(
      model="claude-opus-5-6",
      max_tokens=1024,
      messages=[{"role": "user", "content": "Hello, Claude"}],
      user_profile_id=profile_id,
  )

  print(message)
  ```

  ```typescript TypeScript
  const client = new Anthropic();

  const message = await client.messages.create({
    model: "claude-opus-5-6",
    max_tokens: 1024,
    messages: [{ role: "user", content: "Hello, Claude" }],
    user_profile_id: profileId
  });

  console.log(message);
  ```

  ```csharp C#
  AnthropicClient client = new();

  var parameters = new MessageCreateParams
  {
      Model = Model.ClaudeOpus5_6,
      MaxTokens = 1024,
      Messages = [new UserMessageParam { Content = "Hello, Claude" }],
      UserProfileID = profileId
  };
  var message = await client.Messages.Create(parameters);

  Console.WriteLine(message);
  ```

  ```go Go
  client := anthropic.NewClient()

  message, err := client.Messages.New(context.Background(), anthropic.MessageNewParams{
  	Model:     anthropic.ModelClaudeOpus5_6,
  	MaxTokens: 1024,
  	Messages: []anthropic.MessageParam{
  		anthropic.NewUserMessage(anthropic.NewTextBlock("Hello, Claude")),
  	},
  	UserProfileID: anthropic.String(profileID),
  })
  if err != nil {
  	log.Fatal(err)
  }

  fmt.Println(message)
  ```

  ```java Java
  import com.anthropic.models.messages.MessageCreateParams;
  import com.anthropic.models.messages.Model;

  void main() {
      AnthropicClient client = AnthropicOkHttpClient.fromEnv();

      var params = MessageCreateParams.builder()
          .model(Model.CLAUDE_OPUS_5_6)
          .maxTokens(1024L)
          .addUserMessage("Hello, Claude")
          .userProfileId(profileId)
          .build();
      var message = client.messages().create(params);

      IO.println(message);
  }
  ```

  ```php PHP
  $client = new Client();

  $message = $client->messages->create(
      maxTokens: 1024,
      messages: [['role' => 'user', 'content' => 'Hello, Claude']],
      model: Model::CLAUDE_OPUS_5_6,
      userProfileID: $profileId,
  );

  echo json_encode($message, JSON_PRETTY_PRINT), PHP_EOL;
  ```

  ```ruby Ruby
  client = Anthropic::Client.new

  message = client.messages.create(
    model: Anthropic::Model::CLAUDE_OPUS_5_6,
    max_tokens: 1024,
    messages: [{ role: "user", content: "Hello, Claude" }],
    user_profile_id: profile_id
  )

  puts message
  ```

  ```rust Rust
  let client = Client::from_env()?;

  let question = MessageParam::user("Hello, Claude");
  let params = MessageCreateParams::builder()
      .model(Model::ClaudeOpus5_6)
      .max_tokens(1024)
      .messages([question])
      .user_profile_id(&profile_id)
      .build();
  let message = client.messages().create(params).await?;

  println!("{message:#?}");
  ```
</CodeGroup>

Send the header the same way on [token counting](https://platform.claude.com/docs/en/build-with-claude/token-counting), [Message Batches](https://platform.claude.com/docs/en/build-with-claude/batch-processing), and [OpenAI SDK compatibility](https://platform.claude.com/docs/en/cli-sdks-libraries/libraries/openai-sdk) requests. On `/v1/chat/completions`, the API ignores `user_profile_id` in the request body, so use the header there too. A batch’s header applies to every request in it, so put only one end customer’s requests in each batch.

On Amazon Bedrock, the [ID goes in the request body](https://platform.claude.com/docs/en/manage-claude/user-profiles/platforms#amazon-bedrock) instead. For other cloud platforms, see [Use user profiles on a cloud platform](https://platform.claude.com/docs/en/manage-claude/user-profiles/platforms). To send the ID from the Claude Agent SDK or Claude Code, see [If you use the Claude Agent SDK or Claude Code](https://platform.claude.com/docs/en/manage-claude/user-profiles/attribute-requests#if-you-use-the-agent-sdk-or-claude-code). Claude Managed Agents sessions [ignore user profile IDs](https://platform.claude.com/docs/en/manage-claude/user-profiles/attribute-requests#if-you-use-claude-managed-agents).

Here’s how the API handles the ID:

* **No ID:** The request isn’t attributed to any end customer.
* **A malformed or unrecognized ID:** The Claude API rejects the request with a `400`. See [If a request returns a `400`](https://platform.claude.com/docs/en/manage-claude/user-profiles/attribute-requests#if-a-request-returns-a-400).
* **A mid-conversation switch to or from a `passthrough` ID:** The conversation can lose its earlier thinking blocks. See [If the ID changes during a conversation](https://platform.claude.com/docs/en/manage-claude/user-profiles/attribute-requests#if-the-id-changes-during-a-conversation).

To bill a user profile’s requests to that customer’s own Claude organization, see [Linked billing](https://platform.claude.com/docs/en/manage-claude/oauth-apps/linked-billing).

### Identify one person within a company

A company’s user profile stands for the company, not the person a request comes from. If a request comes from one person you can identify, also set [`metadata.user_id`](https://platform.claude.com/docs/en/api/messages/create) on the Messages request to an identifier for them. That field sits in the request’s own `metadata` object, not in the user profile’s `metadata` field. The identifier is optional.

## Check that your end customers’ requests carry a user profile ID

A successful response doesn’t prove that the user profile ID reached the API, because the response doesn’t repeat the ID. A code path you missed can leave the ID out, and a proxy or gateway can drop the header.

On the Claude API and Claude Models on Google Cloud (Anthropic managed), you can measure what Anthropic received with a usage report. Call the [usage endpoint](https://platform.claude.com/docs/en/manage-claude/usage-cost-analytics-api#usage-endpoint) with `group_by[]=user_profile_id`, `limit=1000`, no `time_bucket_width`, and a short, recent range, such as one day. The [Usage and Cost Analytics API](https://platform.claude.com/docs/en/manage-claude/usage-cost-analytics-api) is in beta, so check its page for the beta header and the credentials to send.

The report has a row for each user profile with usage. One more row, whose `user_profile_id` is `null`, covers the usage that named no user profile. Page through the whole report, then compare that row’s `requests` with the total across all rows. Before you trust the result, see [If you measure with the usage report](https://platform.claude.com/docs/en/manage-claude/user-profiles/attribute-requests#if-you-measure-with-the-usage-report).

You can also check in these ways, which don’t need the usage report:

* **Count in your own logs:** Log the ID with each request, and then count the end-customer requests that went out without it. Your logs show what you sent, though, not what arrived.
* **Test each code path:** Send one request with a malformed ID, such as `not-a-profile`, and the same request with a real ID. If the first returns a `400` and the second succeeds, the API reads the ID on that path. If the first succeeds, it doesn’t.
* **Spot-check one request:** On the Claude API, open a request on the [**Logs**](https://platform.claude.com/messages/logs) page in the Claude Console. If it carried a user profile ID, it shows the ID as **User profile**. The page lists Messages API requests from the last 30 days, but not batch, Claude Code, Claude Agent SDK, or Claude Managed Agents requests.
* **Ask for confirmation:** Ask your account team what share of your end-customer requests carry a user profile ID.

If you want to offer zero data retention, continue with [Offer zero data retention to your end customers](https://platform.claude.com/docs/en/manage-claude/user-profiles/offer-zero-data-retention).

## Rules and special cases

### Which role a credential needs

These rules apply to a credential that creates or manages user profiles. If the credential belongs to a person, they need the developer, admin, owner, or primary owner role in the organization. If the credential belongs to a service account, the developer or admin role in the organization or the workspace works.

### If a workspace has a user profile attached

Once a workspace has a user profile attached, every inference request through it must carry that user profile’s ID. The API rejects a request with a different ID or none.

To [delete the user profile](https://platform.claude.com/docs/en/manage-claude/user-profiles/manage-profiles#delete-a-profile), you first have to archive the workspace, and archiving can’t be undone. See [If the user profile is attached to a workspace](https://platform.claude.com/docs/en/manage-claude/user-profiles/manage-profiles#if-the-user-profile-is-attached-to-a-workspace).

You attach a user profile by setting `user_profile_id` in [Create Workspace](https://platform.claude.com/docs/en/api/organization/workspaces/create) or [Update Workspace](https://platform.claude.com/docs/en/api/organization/workspaces/update).

### If the ID changes during a conversation

Send the same `passthrough` user profile ID on every request in a conversation. A switch between that ID and any other ID, or no ID, has these effects:

* **Thinking blocks:** The API can drop earlier blocks, as it does [blocks from another account](https://platform.claude.com/docs/en/build-with-claude/preserved-thinking#account-bound-thinking). Claude then answers without that reasoning.
* **Token counting:** The count can leave out those blocks, so send the ID when you count tokens too.
* **Message threads:** If you use a [message thread](https://platform.claude.com/docs/en/build-with-claude/message-threads), a request to continue it returns a `404` error. The SDK thread helper then [replays the conversation in a new thread](https://platform.claude.com/docs/en/build-with-claude/message-threads#recover).

When you first start sending an end customer’s `passthrough` ID, expect these effects in their conversations already in progress. Send the ID anyway.

### If a request returns a `400`

The Claude API and Claude Platform on AWS check the ID on every request. So do Claude Models on Google Cloud (Anthropic managed) and Microsoft Foundry deployments [hosted on Anthropic](https://platform.claude.com/docs/en/build-with-claude/claude-in-microsoft-foundry#hosting-options). If the check fails, they return a `400` error of type `invalid_request_error`. The check can fail in cases such as these:

* The ID is malformed.
* Outside Microsoft Foundry, the request and the user profile come from different organizations. Both can be yours, such as one on the Claude API and one on Claude Platform on AWS. Your Anthropic account team can have one share its user profiles with the other.
* On a Microsoft Foundry deployment hosted on Anthropic, the [organization that holds your Foundry resource isn’t linked](https://platform.claude.com/docs/en/manage-claude/user-profiles/platforms#microsoft-foundry) to the one that created the user profile.

For Claude Models on Google Cloud (Google managed) and Amazon Bedrock, see [How each platform checks the ID](https://platform.claude.com/docs/en/manage-claude/user-profiles/platforms#how-each-platform-checks-the-id).

### If you send a batch

Unless the workspace has a [user profile attached](https://platform.claude.com/docs/en/manage-claude/user-profiles/attribute-requests#if-a-workspace-has-a-profile-attached), creating a message batch checks only the ID’s format. If a well-formed ID would fail the [rest of the check](https://platform.claude.com/docs/en/manage-claude/user-profiles/attribute-requests#if-a-request-returns-a-400), the batch is still created. Each request in it then fails with an `errored` result that contains an `invalid_request_error`.

### If a create call times out

Because the SDK can retry a request that times out, one create call can leave you with two user profiles. Store and send only the ID the response returns. The other user profile is harmless, and you can delete it.

### If you measure with the usage report

Keep these limits of the report in mind:

* **Only a `null` row:** The report might leave out your user profiles, so [use the other checks](https://platform.claude.com/docs/en/manage-claude/user-profiles/attribute-requests#check-your-traffic).
* **Other usage in the `null` row:** This row also counts usage that isn’t a request, such as code execution container time. To separate it out, also group by `product` and ignore the rows whose `product` is `null`.
* **Range:** A long range can time out, and it also counts traffic from before you started sending user profile IDs.
* **Delay:** Data typically appears within 4 hours and can take up to 24 hours. See [Data freshness](https://platform.claude.com/docs/en/manage-claude/usage-cost-analytics-api#data-freshness).

### If you use Claude Managed Agents

[Claude Managed Agents](https://platform.claude.com/docs/en/managed-agents/overview) sessions ignore the user profile ID header, so their usage isn’t attributed to an end customer. If you use them to serve end customers, contact your account team.

### If you use the Claude Agent SDK or Claude Code

Add `anthropic-user-profile-id` as a [custom header](https://code.claude.com/docs/en/env-vars) on the requests that the Claude Agent SDK or Claude Code makes. A custom header applies to the whole process, so run a separate process for each end customer. Use a credential from the organization that created the user profile, not a claude.ai login. On Amazon Bedrock, contact your account team instead.