---
title: How user profiles work
url: https://platform.claude.com/docs/en/manage-claude/user-profiles/how-user-profiles-work
description: User profiles let Anthropic tell your customers' traffic apart from yours and from each other, with no identifying information required. Learn when you need them.
---

A user profile lets Anthropic tell one customer’s requests apart from yours and other customers’, whether that customer is a person or a company. It matters when your customers (“end customers”) use Claude through your product or platform, because their requests arrive under your organization. With a user profile for each end customer, a safety restriction or ban can apply to one user profile instead of your whole organization. Creating and using a user profile doesn’t require identifying information about the end customer.

## How it works

Suppose your platform serves two companies through your organization. You create a user profile for each and send that user profile’s ID on the company’s requests. If one company’s requests lead to a safety enforcement action, such as a [restriction or a ban](https://platform.claude.com/docs/en/manage-claude/user-profiles/manage-profiles#check-whether-anthropic-has-restricted-or-banned-a-profile), it can apply to that company’s user profile. When it does, the other company’s requests are unaffected.

Without user profiles, all of those requests arrive under your organization, and at most a free-text [`metadata.user_id`](https://platform.claude.com/docs/en/api/messages/create) tells them apart. Anthropic runs automated safety classifiers over API traffic, so one end customer can then trigger an enforcement action that applies to your whole organization.

You create a user profile once for each end customer, and Anthropic gives it an opaque ID that holds none of the details you provide. You send that ID on every request you make for that end customer. Any details you add, such as a name or metadata, are optional. To start, see [Create user profiles and attribute requests](https://platform.claude.com/docs/en/manage-claude/user-profiles/attribute-requests).

On their own, user profiles don’t change billing or pricing. If you use [Linked billing](https://platform.claude.com/docs/en/manage-claude/oauth-apps/linked-billing), a user profile is also how you identify the customer to bill.

### What a user profile contains and how Anthropic uses it

A user profile contains only what you send about the end customer, plus any [program status](https://platform.claude.com/docs/en/manage-claude/user-profiles-verification-portal#after-the-end-customer-links-the-profile) or enforcement status that Anthropic sets. It doesn’t contain conversation content. Anthropic uses the details you send to attribute requests, to monitor for abuse, for enforcement of the [Usage Policy](https://www.anthropic.com/legal/aup), and to enable application and access to trusted access programs. Anthropic doesn’t verify the details.

Anthropic processes user profiles in accordance with the [Privacy Policy](https://www.anthropic.com/legal/privacy). The [feature eligibility tables](https://platform.claude.com/docs/en/manage-claude/api-and-data-retention#feature-eligibility) cover how long Anthropic keeps user profile data.

How much you send is up to you, because every field is optional. A [`POST /v1/user_profiles`](https://platform.claude.com/docs/en/api/user_profiles/create) request can even send an empty JSON object, `{}`. Without an `access_type`, the request makes an [`application` user profile](https://platform.claude.com/docs/en/manage-claude/user-profiles/attribute-requests#decide-who-gets-a-profile), the type for end customers who use your product. A fuller request adds other details:

```json
{
  "external_user_details": {
    "entity_type": "individual",
    "country": "ES",
    "reference_id": "user-4821",
    "onboarded_at": "2026-03-15T10:00:00Z",
    "account_status": "active",
    "email_hash": "8fac453d04351152e705c17d1ce2a0f079400e2a0edf662e97d803427fd608c9"
  },
  "metadata": {
    "plan": "pro"
  }
}
```

Either request returns the user profile with its `uprof_` ID, as in the [example response](https://platform.claude.com/docs/en/manage-claude/user-profiles/attribute-requests#send-the-create-request). For the rules on these fields, see [Details that a user profile can hold](https://platform.claude.com/docs/en/manage-claude/user-profiles/attribute-requests#what-to-tell-anthropic-about-an-end-customer).

## When to use it

User profiles are for you if you offer Claude in a product or service to people outside your company. That goes for gateways, routers, and resellers too.

Whether you need user profiles depends on who the requests are for:

| Requests | User profiles |
| ----- | ----- |
| For end customers who get [zero data retention (ZDR)](https://platform.claude.com/docs/en/manage-claude/user-profiles/offer-zero-data-retention) from you on [certain models](https://platform.claude.com/docs/en/manage-claude/api-and-data-retention#model-specific-data-retention-requirements) | Required |
| For end customers who use an Anthropic program, such as the Cyber Verification Program, through your platform | Required |
| For your other end customers | Required if Anthropic has told you that your platform must use user profiles |
| For your own usage | Not needed |

On [certain models](https://platform.claude.com/docs/en/manage-claude/api-and-data-retention#model-specific-data-retention-requirements), you need terms before you offer end customers ZDR in [promptable offerings](https://platform.claude.com/docs/en/manage-claude/user-profiles/promptable-offerings). Ask your account team whether this applies to the models you offer and by what date to set up user profiles. You don’t need the [ZDR terms](https://platform.claude.com/docs/en/manage-claude/user-profiles/offer-zero-data-retention) to offer any model with standard data retention.

An end customer’s approval for an Anthropic program, such as the [Cyber Verification Program](https://support.claude.com/en/articles/14604842), belongs to them, not to your platform. For how it might apply through your platform, see [Send an end customer a link to the Verification Portal](https://platform.claude.com/docs/en/manage-claude/user-profiles-verification-portal).

If Anthropic hasn’t told you that your platform needs user profiles, or you aren’t sure about part of your product, ask your account team. If you don’t have one, ask [Anthropic support](https://support.claude.com/en/articles/9015913-how-to-get-support).

End users are the people outside your company who use your product or service. If your end users cannot direct or prompt the model, ask your account team before you create any user profiles.

If you offer end customers [Enterprise Frontier Safeguards](https://platform.claude.com/docs/en/manage-claude/enterprise-frontier-safeguards/overview) or offer them zero data retention on [certain models](https://platform.claude.com/docs/en/manage-claude/api-and-data-retention#model-specific-data-retention-requirements), first [classify each offering](https://platform.claude.com/docs/en/manage-claude/user-profiles/promptable-offerings#classify-an-offering). The classification sets how many user profiles you need.