---
title: Let end customers apply for zero data retention
url: https://platform.claude.com/docs/en/manage-claude/user-profiles/end-customer-applications
description: Send end customers a link to apply to Anthropic for zero data retention (ZDR) and move their traffic after Anthropic approves them.
---

Follow these steps if Anthropic told you that your customers (“end customers”) apply to Anthropic directly for zero data retention (ZDR) on [Covered Models](https://platform.claude.com/docs/en/manage-claude/api-and-data-retention#model-specific-data-retention-requirements). Each end customer applies in the [Verification Portal](https://portal.anthropic.com) from an enrollment link that you send. Anthropic reviews each application, which can take several weeks.

Your Legacy ZDR arrangement provides ZDR, and the terms in step 2 extend it to the Covered Models they cover. Anthropic’s approval sets which end customers can use ZDR on those models.

You do steps 1 and 2 once and steps 3–6 for each end customer.

Some cases take a different route:

* **You check and mark end customers yourself:** Follow [Check which end customers are eligible](https://platform.claude.com/docs/en/manage-claude/user-profiles/check-eligibility) instead.
* **Your end users can’t direct or prompt the model:** Read [If your end users can’t direct or prompt the model](https://platform.claude.com/docs/en/manage-claude/user-profiles/check-eligibility#if-your-end-users-cant-prompt-the-model) first.
* **You use a cloud platform:** Read [If you use a cloud platform](https://platform.claude.com/docs/en/manage-claude/user-profiles/end-customer-applications#cloud-platforms) first.
* **An end customer wants Enterprise Frontier Safeguards too:** Follow this page for ZDR. For Enterprise Frontier Safeguards, follow [Onboard a customer who applies to Anthropic](https://platform.claude.com/docs/en/manage-claude/enterprise-frontier-safeguards/platforms-onboard#customers-who-apply).

## Who can apply

Refer only end customers who need ZDR and are likely to qualify.

The application is for an end customer that meets all of these conditions:

* It’s an established company that Anthropic can verify from public records.
* It has a direct agreement with you.
* It uses your product for its own internal business use.

A company that buys API access from you (a `passthrough` user profile) can’t get ZDR this way. See [Decide who gets a user profile](https://platform.claude.com/docs/en/manage-claude/user-profiles/attribute-requests#decide-who-gets-a-profile).

End customers fill in the Enterprise Frontier Safeguards application under **Programs** in the portal, even if they need only ZDR.

## Before you begin

You need the following:

* **A Legacy ZDR arrangement:** The organization that serves end customers needs a [Legacy ZDR arrangement](https://platform.claude.com/docs/en/manage-claude/api-and-data-retention#zero-data-retention-zdr-scope). If it has none, ask your account team.
* **Your company’s approval:** Anthropic must approve your company for [Enterprise Frontier Safeguards](https://platform.claude.com/docs/en/manage-claude/enterprise-frontier-safeguards/overview). You don’t have to set it up, and you can accept the terms in step 2 before you’re approved. If your company isn’t approved, [apply for Enterprise Frontier Safeguards](https://platform.claude.com/docs/en/manage-claude/enterprise-frontier-safeguards/apply).
* **An organization that creates user profiles and links:** It’s on the Claude API, set to [**Customer use**](https://platform.claude.com/docs/en/manage-claude/enterprise-frontier-safeguards/setup-console#accept-the-terms-steps) in the portal, and without [HIPAA readiness](https://platform.claude.com/docs/en/manage-claude/api-and-data-retention#hipaa-readiness). It’s usually the organization that serves end customers. If you have none, ask your account team.
* **An admin who can accept the terms:** Find out [who can accept the terms](https://platform.claude.com/docs/en/manage-claude/user-profiles/check-eligibility#accept-the-terms) and how to open the Verification Portal.

## 1. Separate your traffic

You need two workspaces: one with ZDR for approved end customers, and one with 30-day retention for all others. Create and test them with the steps in [Separate eligible traffic](https://platform.claude.com/docs/en/manage-claude/user-profiles/check-eligibility#separate-eligible-traffic). On this path, “eligible” means that Anthropic approved the end customer.

Until Anthropic approves an end customer, send all their requests to the models that your terms cover through the workspace with 30-day retention.

If Anthropic has given you a later date for a specific model, separate that model’s traffic by that date instead. To use that model with ZDR before that date, accept the terms in step 2. If you also use other models that the terms cover, separate their traffic before you accept.

## 2. Accept the terms

<Warning>
  Finish step 1 first, unless you use only a model that has a later date. Accepting the terms turns on ZDR access to the models they cover in every workspace without 30-day retention, including the Default Workspace. End customers who aren’t approved would get ZDR there.
</Warning>

Have the admin [accept the **Platform Zero Data Retention terms**](https://platform.claude.com/docs/en/manage-claude/user-profiles/check-eligibility#accept-the-terms) in the Verification Portal. The Enterprise Frontier Safeguards terms don’t replace them. If the terms don’t show, ask your account team.

Then, [check that access is on](https://platform.claude.com/docs/en/manage-claude/user-profiles/check-eligibility#check-access). Don’t move any end customer’s traffic until step 6.

## 3. Create user profiles

[Create a user profile for each end customer](https://platform.claude.com/docs/en/manage-claude/user-profiles/attribute-requests#create-a-profile-for-each-end-customer) with `access_type` (java, php: `accessType`; csharp, go: `AccessType`; cli: `--access-type`) set to `application`, the default. Then, [attribute each request](https://platform.claude.com/docs/en/manage-claude/user-profiles/attribute-requests#attribute-each-request) for that end customer with the user profile’s ID.

## 4. Send the enrollment link

Send links only to the end customers that [Who can apply](https://platform.claude.com/docs/en/manage-claude/user-profiles/end-customer-applications#who-can-apply) describes.

First, send the end customer [Apply from a vendor’s link](https://platform.claude.com/docs/en/manage-claude/enterprise-frontier-safeguards/apply-from-a-link), so that they can gather what the application asks for.

When they’re ready, [create an enrollment link](https://platform.claude.com/docs/en/manage-claude/user-profiles-verification-portal#create-the-link) for their user profile. Only an admin of their Anthropic organization can apply. If they have no organization, they create one from the link. An end customer that Anthropic already approved links the user profile and doesn’t apply again.

If creating the link returns a `404` and the user profile ID is right, check that you accepted the terms and that the organization is set to **Customer use**. Access can take a few minutes. If the error continues, ask your account team.

## 5. Check for approval

Don’t send a beta whose name starts with `user-profiles-`, because some of them leave the status out. [Retrieve each user profile](https://platform.claude.com/docs/en/api/user_profiles/retrieve) by its ID, because the list call doesn’t return the status:

<CodeGroup>
  <CodeGroupItem>
    This sample gets an access token from [CLI sign-in](https://platform.claude.com/docs/en/cli-sdks-libraries/cli/authentication). A workload sends its [federation token](https://platform.claude.com/docs/en/manage-claude/workload-identity-federation#authenticate-from-your-workload) instead, and a key holder sends a Developer API key in the `x-api-key` header.

    ```bash cURL
    curl "https://api.anthropic.com/v1/user_profiles/$PROFILE_ID" \
      -H "Authorization: Bearer $(ant auth print-credentials --access-token)" \
      -H "anthropic-version: 2026-10-21"
    ```
  </CodeGroupItem>

  ```bash CLI
  ant user-profiles retrieve --user-profile-id "$PROFILE_ID"
  ```

  ```python Python
  client = anthropic.Anthropic()

  profile = client.user_profiles.retrieve(profile_id)

  print(profile.programs)
  ```

  ```typescript TypeScript
  const client = new Anthropic();

  const profile = await client.userProfiles.retrieve(profileId);

  console.log(profile.programs);
  ```

  ```csharp C#
  AnthropicClient client = new();

  var profile = await client.UserProfiles.Retrieve(profileId);

  Console.WriteLine(profile.Programs);
  ```

  ```go Go
  client := anthropic.NewClient()

  profile, err := client.UserProfiles.Get(
  	context.Background(),
  	profileID,
  	anthropic.UserProfileGetParams{},
  )
  if err != nil {
  	log.Fatal(err)
  }

  fmt.Println(profile.Programs.RawJSON())
  ```

  ```java Java
  AnthropicClient client = AnthropicOkHttpClient.fromEnv();

  var profile = client.userProfiles().retrieve(profileId);

  IO.println(profile.programs());
  ```

  ```php PHP
  $client = new Client();

  $profile = $client->userProfiles->retrieve($profileId);

  echo json_encode($profile->programs, JSON_PRETTY_PRINT), PHP_EOL;
  ```

  ```ruby Ruby
  client = Anthropic::Client.new

  profile = client.user_profiles.retrieve(profile_id)

  puts profile.programs
  ```

  ```rust Rust
  let client = Client::from_env()?;

  let profile = client.user_profiles().retrieve(&profile_id).await?;

  println!("{:#?}", profile.programs);
  ```
</CodeGroup>

In the response, read the status of the data retention exemption. For an approved end customer, it looks like this:

```json
{
  "programs": {
    "efs": {
      "features": {
        "data_retention_exemption": {
          "status": "active"
        }
      }
    }
  }
}
```

If the status is `active`, go to step 6. For any other status, or none, keep the end customer’s requests in the workspace with 30-day retention. The response gives no reason, so check in this order:

1. Ask the end customer whether their application is in review, declined, or still approved.
2. Ask whether they linked the user profile to the organization that Anthropic approved.
3. Check that you meet every requirement in [Before you begin](https://platform.claude.com/docs/en/manage-claude/user-profiles/end-customer-applications#before-you-begin), that you [accepted the terms](https://platform.claude.com/docs/en/manage-claude/user-profiles/end-customer-applications#accept-the-terms), and that you [set the access type](https://platform.claude.com/docs/en/manage-claude/user-profiles/end-customer-applications#create-user-profiles) to `application`.
4. If the end customer is approved and the status still isn’t `active`, ask your account team to have Anthropic check the user profile.

## 6. Move the traffic

When the status is `active`, send the end customer’s requests through the workspace with ZDR. If the end customer serves Claude to their own customers, only their internal use gets ZDR. Keep their other requests in the workspace with 30-day retention. Tell the end customer that ZDR applies only after you move their traffic.

## Keep checking approvals

Anthropic can withdraw an approval, and a request through the wrong workspace returns no error. Check each status on a schedule. If it’s no longer `active`, move the end customer’s requests back to the workspace with 30-day retention.

## Stop offering ZDR to an end customer

Tell the end customer first. Then, move their requests to the workspace with 30-day retention.

## If you use a cloud platform

Contact your account team before step 2, because they might need to set up access first. You still create user profiles and links from an organization on the Claude API. On Claude Models on Google Cloud (Google managed), [keep ZDR off the project](https://platform.claude.com/docs/en/manage-claude/user-profiles/check-eligibility#keep-zdr-off-a-google-cloud-project) that serves end customers who aren’t approved.

On Claude Models on Google Cloud (Google managed) and Amazon Bedrock, you also need linked Google Cloud projects or AWS accounts, which you can’t unlink yourself. Link the ones that [Use user profiles on a cloud platform](https://platform.claude.com/docs/en/manage-claude/user-profiles/platforms) names. On Microsoft Foundry, ask your account team to [link your Foundry organization](https://platform.claude.com/docs/en/manage-claude/user-profiles/platforms#microsoft-foundry). On all three, ZDR can cover the whole account, project, or subscription, so ask your account team how to send approved traffic. To turn on ZDR on Amazon Bedrock, see [Set up ZDR for your end customers](https://platform.claude.com/docs/en/manage-claude/user-profiles/offer-zero-data-retention?cloud=aws_bedrock#set-up-zdr).