---
title: Manage user profiles
url: https://platform.claude.com/docs/en/manage-claude/user-profiles/manage-profiles
description: Check whether Anthropic has restricted or banned a user profile, update a user profile when an end customer's details change, and delete a user profile.
---

After you [create a user profile for each end customer](https://platform.claude.com/docs/en/manage-claude/user-profiles/attribute-requests#create-a-profile-for-each-end-customer), you can check whether Anthropic has restricted or banned any of those user profiles. You can also update a user profile when an end customer’s details change. You can delete the user profile when they leave or ask you to erase their data.

## Before you begin

You need two things:

* **The user profile’s ID:** The `uprof_` ID you stored when you created the user profile. The examples on this page read it from a variable.
* **Credentials for the organization that created the user profile:** Use the ones you created the user profile with (see [Create user profiles and attribute requests](https://platform.claude.com/docs/en/manage-claude/user-profiles/attribute-requests#before-you-begin)).

## Check whether Anthropic has restricted or banned a user profile

Anthropic can restrict or ban one of your user profiles. An enforcement action (“action”) is a restriction or a ban on a user profile. While an action is open, Anthropic can refuse some or all inference requests that carry the user profile’s ID. Your other end customers’ requests aren’t affected.

* **A restriction** limits how Anthropic serves the end customer until it ends, and some of their requests might still succeed.
* **A ban** means that Anthropic has stopped serving the end customer where the ban applies and doesn’t plan to serve them there again. It has no end date, and they can’t clear it.

### Find user profiles that have an open action

There are two ways to check:

* **One user profile:** Retrieve it with [`GET /v1/user_profiles/{id}`](https://platform.claude.com/docs/en/api/user_profiles/retrieve).
* **Every user profile that has an open action:** [List your user profiles](https://platform.claude.com/docs/en/api/user_profiles/list) with `enforcement_status[]=restricted` and `enforcement_status[]=banned`.

A list response might hold no user profiles or fewer than `limit` before the list ends, so keep requesting pages until `next_page` is `null`.

To find out when an action opens or ends, list your user profiles at regular intervals. Compare `enforcement_status` and `enforcement_actions` with what you saw last time. If a user profile drops out of the list, it either shows no open action or was deleted.

Anthropic doesn’t send webhook events for these changes.

### Read the enforcement fields

Each user profile in a create, retrieve, update, or list response carries two fields, `enforcement_status` and `enforcement_actions`.

The following example shows these two fields on a retrieved user profile and leaves out most of its other fields:

```json
{
  "type": "user_profile",
  "id": "uprof_011CZkZCu8hGbp5mYRQgUmz9",
  "enforcement_status": "restricted",
  "enforcement_actions": [
    {
      "type": "restriction",
      "id": "enac_011CZkZEq4TnWb7xLfRgPm2v",
      "reason": "fraud_or_abuse",
      "action": null,
      "opened_at": "2026-10-02T19:30:00Z",
      "expires_at": null
    }
  ]
}
```

`enforcement_status` summarizes the open actions in one value:

* `unrestricted`: The user profile shows no open action.
* `restricted`: At least one action is open and none of them is a ban. If a restriction has an end date, you don’t need to stop serving the end customer. Such a restriction might cover only some models.
* `banned`: A ban is open.

`enforcement_actions` lists the open actions and is empty when there are none. Each action has these fields:

* `type`: `restriction` or `ban`.
* `id`: The action’s ID, which starts with `enac_`.
* `reason`: Why Anthropic opened the action. It’s one of `unsupported_region`, `fraud_or_abuse`, `high_harm`, `usage_policy_violation`, `account_compromise`, or `unspecified`.
* `action`: What the end customer can do to clear the action. It’s always `null`.
* `opened_at`: When Anthropic opened the action.
* `expires_at`: When the action ends by itself. It’s `null` when the action has no end date.

Anthropic can add values to these fields, so make sure your code can handle a [value it doesn’t recognize](https://platform.claude.com/docs/en/manage-claude/user-profiles/manage-profiles#if-a-field-has-a-value-that-you-dont-recognize). An action drops off the `enforcement_actions` list once it ends, so if you need a history, store the actions you read.

Even when `enforcement_status` is `unrestricted`, Anthropic can refuse a request that carries the user profile’s ID for a reason that the enforcement fields don’t show. If you ask Anthropic about a refused request, include its [request ID](https://platform.claude.com/docs/en/api/errors#request-id) and the user profile’s ID.

On Claude Platform on AWS, the enforcement fields don’t always report actions (see [If you use Claude Platform on AWS](https://platform.claude.com/docs/en/manage-claude/user-profiles/manage-profiles#if-you-use-claude-platform-on-aws)). If a response has neither `enforcement_status` nor `enforcement_actions`, see [If the enforcement fields are missing](https://platform.claude.com/docs/en/manage-claude/user-profiles/manage-profiles#if-the-enforcement-fields-are-missing).

## Update a user profile

Update a user profile when the end customer’s details or account status change, for example when a company rebrands or you suspend an account. [`POST /v1/user_profiles/{id}`](https://platform.claude.com/docs/en/api/user_profiles/update) changes only the fields you send:

* `name` and [`access_type`](https://platform.claude.com/docs/en/manage-claude/user-profiles/attribute-requests#decide-who-gets-a-profile) replace the stored value.
* Each field you send in [`external_user_details`](https://platform.claude.com/docs/en/manage-claude/user-profiles/attribute-requests#what-to-tell-anthropic-about-an-end-customer) replaces the stored value. You can’t clear a value, because the API rejects `null` with a `400`.
* `metadata` merges key by key. A key you send overwrites its stored value, an empty string deletes the key, and any key you leave out stays as it is.

The following example marks the account as suspended and deletes a `trial_cohort` metadata key:

<CodeGroup>
  <CodeGroupItem>
    This sample and others like it on this page send an access token from `ANTHROPIC_AUTH_TOKEN`, such as a [Workload Identity Federation](https://platform.claude.com/docs/en/manage-claude/workload-identity-federation#authenticate-from-your-workload) token. Set that variable only in the shell where you run them. The SDK and the CLI also read it, and it takes precedence over federation environment variables and federation profiles.

    ```bash cURL
    curl "https://api.anthropic.com/v1/user_profiles/$PROFILE_ID" \
      -H "Authorization: Bearer $ANTHROPIC_AUTH_TOKEN" \
      -H "anthropic-version: 2026-10-21" \
      -H "content-type: application/json" \
      -d '{
        "external_user_details": {"account_status": "suspended"},
        "metadata": {"trial_cohort": ""}
      }'
    ```
  </CodeGroupItem>

  ```bash CLI
  ant user-profiles update \
    --user-profile-id "$PROFILE_ID" \
    --external-user-details '{account_status: suspended}' \
    --metadata '{trial_cohort: ""}'
  ```

  ```python Python
  client = anthropic.Anthropic()

  profile = client.user_profiles.update(
      profile_id,
      external_user_details={"account_status": "suspended"},
      metadata={"trial_cohort": ""},
  )

  print(profile)
  ```

  ```typescript TypeScript
  const client = new Anthropic();

  const profile = await client.userProfiles.update(profileId, {
    external_user_details: { account_status: "suspended" },
    metadata: { trial_cohort: "" }
  });

  console.log(profile);
  ```

  ```csharp C#
  AnthropicClient client = new();

  var profile = await client.UserProfiles.Update(profileId, new()
  {
      ExternalUserDetails = new()
      {
          AccountStatus = UserProfileExternalUserAccountStatus.Suspended
      },
      Metadata = new Dictionary<string, string> { ["trial_cohort"] = "" }
  });

  Console.WriteLine(profile);
  ```

  ```go Go
  client := anthropic.NewClient()

  profile, err := client.UserProfiles.Update(
  	context.Background(),
  	profileID,
  	anthropic.UserProfileUpdateParams{
  		ExternalUserDetails: anthropic.UserProfileExternalUserDetailsParams{
  			AccountStatus: anthropic.UserProfileExternalUserAccountStatusSuspended,
  		},
  		Metadata: map[string]string{"trial_cohort": ""},
  	},
  )
  if err != nil {
  	log.Fatal(err)
  }

  fmt.Println(profile)
  ```

  ```java Java
  import com.anthropic.core.JsonValue;
  import com.anthropic.models.userprofiles.UserProfileExternalUserAccountStatus;
  import com.anthropic.models.userprofiles.UserProfileExternalUserDetailsParams;
  import com.anthropic.models.userprofiles.UserProfileUpdateParams;

  void main() {
      AnthropicClient client = AnthropicOkHttpClient.fromEnv();

      var params = UserProfileUpdateParams.builder()
          .userProfileId(profileId)
          .externalUserDetails(UserProfileExternalUserDetailsParams.builder()
              .accountStatus(UserProfileExternalUserAccountStatus.SUSPENDED)
              .build())
          .metadata(UserProfileUpdateParams.Metadata.builder()
              .putAdditionalProperty("trial_cohort", JsonValue.from(""))
              .build())
          .build();
      var profile = client.userProfiles().update(params);

      IO.println(profile);
  }
  ```

  ```php PHP
  $client = new Client();

  $profile = $client->userProfiles->update(
      $profileId,
      externalUserDetails: ['accountStatus' => 'suspended'],
      metadata: ['trial_cohort' => ''],
  );

  echo json_encode($profile, JSON_PRETTY_PRINT), PHP_EOL;
  ```

  ```ruby Ruby
  client = Anthropic::Client.new

  profile = client.user_profiles.update(
    profile_id,
    external_user_details: { account_status: :suspended },
    metadata: { trial_cohort: "" }
  )

  puts profile
  ```

  ```rust Rust
  let client = Client::from_env()?;

  let details = UserProfileExternalUserDetailsParams::new()
      .account_status(UserProfileExternalUserAccountStatus::Suspended);
  let params = UserProfileUpdateParams::new(&profile_id)
      .external_user_details(details)
      .metadata([("trial_cohort", "")]);
  let profile = client.user_profiles().update(params).await?;

  println!("{profile:#?}");
  ```
</CodeGroup>

`enforcement_status` is separate from `external_user_details.account_status`, which records your own decision about the account. Anthropic sets `enforcement_status` and `enforcement_actions`, so if a create or update request includes either of these fields, the API returns a `400`.

## Delete a user profile

[`DELETE /v1/user_profiles/{id}`](https://platform.claude.com/docs/en/api/user_profiles/delete) deletes a user profile and the details you supplied for it, including `name`, `external_user_details`, and `metadata`. It doesn’t remove the trust and safety records that Anthropic keeps about that user profile ID.

A delete doesn’t remove your workspaces or the data stored in them, such as files and message batch results.

Delete a user profile when an end customer closes their account or asks you to erase their data:

* **The end customer leaves:** Stop sending the user profile’s ID on their requests, and then delete the user profile.
* **The end customer stays with you after an erasure request:** If you offer them zero data retention (ZDR), first see [If you replace a user profile](https://platform.claude.com/docs/en/manage-claude/user-profiles/check-eligibility#replace-a-user-profile). Create a new user profile, switch their requests to its ID, and then delete the old user profile.

If the user profile is attached to a workspace, the API refuses the delete with a `400` until you archive that workspace. Archiving a workspace can’t be undone. It stops all requests through that workspace, and you can no longer reach its files or batch results. Before you switch IDs or delete, see [If the user profile is attached to a workspace](https://platform.claude.com/docs/en/manage-claude/user-profiles/manage-profiles#if-the-user-profile-is-attached-to-a-workspace).

<Warning>
  You can’t undo a delete.
</Warning>

The following example deletes a user profile:

<CodeGroup>
  ```bash cURL
  curl -X DELETE "https://api.anthropic.com/v1/user_profiles/$PROFILE_ID" \
    -H "Authorization: Bearer $ANTHROPIC_AUTH_TOKEN" \
    -H "anthropic-version: 2026-10-21"
  ```

  ```bash CLI
  ant user-profiles delete --user-profile-id "$PROFILE_ID"
  ```

  ```python Python
  client = anthropic.Anthropic()

  deleted = client.user_profiles.delete(profile_id)

  print(deleted.id)
  ```

  ```typescript TypeScript
  const client = new Anthropic();

  const deleted = await client.userProfiles.delete(profileId);

  console.log(deleted.id);
  ```

  ```csharp C#
  AnthropicClient client = new();

  var deleted = await client.UserProfiles.Delete(profileId);

  Console.WriteLine(deleted.ID);
  ```

  ```go Go
  client := anthropic.NewClient()

  deleted, err := client.UserProfiles.Delete(
  	context.Background(),
  	profileID,
  	anthropic.UserProfileDeleteParams{},
  )
  if err != nil {
  	log.Fatal(err)
  }

  fmt.Println(deleted.ID)
  ```

  ```java Java
  void main() {
      AnthropicClient client = AnthropicOkHttpClient.fromEnv();

      var deleted = client.userProfiles().delete(profileId);

      IO.println(deleted.id());
  }
  ```

  ```php PHP
  $client = new Client();

  $deleted = $client->userProfiles->delete($profileId);

  echo $deleted->id, PHP_EOL;
  ```

  ```ruby Ruby
  client = Anthropic::Client.new

  deleted = client.user_profiles.delete(profile_id)

  puts deleted.id
  ```

  ```rust Rust
  let client = Client::from_env()?;

  let deleted = client.user_profiles().delete(profile_id).await?;

  println!("{}", deleted.id);
  ```
</CodeGroup>

The response repeats the ID with `"type": "user_profile_deleted"`. If a delete returns a server error, retry it. If the retry returns a `404`, the first delete went through.

After a delete, the user profile endpoints return a `404` for that ID. For up to about 10 minutes, inference requests that carry the deleted ID can still succeed. After that, the [platforms that check the ID on every request](https://platform.claude.com/docs/en/manage-claude/user-profiles/attribute-requests#if-a-request-returns-a-400) reject them with a `400`. On every platform, stop sending the deleted ID.

## Rules and special cases

### If the user profile is attached to a workspace

Archive every workspace that has the user profile attached, and then delete the user profile. The following steps use the [Admin API](https://platform.claude.com/docs/en/manage-claude/admin-api), which needs admin access. You can also archive a workspace in the Claude Console.

If the end customer stays with you, first set up a new workspace for their new user profile and move their requests to it. You can’t change a workspace’s [attached user profile](https://platform.claude.com/docs/en/manage-claude/user-profiles/attribute-requests#if-a-workspace-has-a-profile-attached), and files and other data don’t move between workspaces. Then, follow these steps for the old user profile.

1. [List your workspaces](https://platform.claude.com/docs/en/api/organization/workspaces/list), read every page, and look for the user profile’s ID in `user_profile_id`. On Claude Platform on AWS, list the workspaces in each AWS account and region that you use.
2. Take what you still need out of each workspace, and delete anything that you have to erase. Archiving doesn’t delete a workspace’s files or message batch results, and afterward you can’t download or delete them.
3. You can’t undo this step, and it stops all requests through the workspace. [Archive each workspace](https://platform.claude.com/docs/en/manage-claude/workspaces#archive-a-workspace).
4. Delete the user profile. Send the request through a workspace that isn’t archived. If the API returns a `400`, follow its message, which can give a time to wait before you retry.

After the delete, each archived workspace still shows the deleted ID in its `user_profile_id` field, and you can’t clear it.

### If a field has a value that you don’t recognize

Treat a value you don’t recognize as follows:

| Field | Treat the value as |
| ----- | ----- |
| `enforcement_status` | `restricted` |
| `enforcement_actions[].type` | `restriction` |
| `enforcement_actions[].reason` | `unspecified` |
| `enforcement_actions[].action` | `null` |

### If you check `updated_at` for changes

Don’t rely on `updated_at` to spot a change, because changes to `enforcement_status` and `enforcement_actions` don’t reliably update it. For what to compare instead, see [Find user profiles that have an open action](https://platform.claude.com/docs/en/manage-claude/user-profiles/manage-profiles#find-profiles-that-have-an-open-action).

### If the enforcement fields are missing

If a response has neither `enforcement_status` nor `enforcement_actions`, check the request’s `anthropic-beta` header. The `user-profiles-2026-09-04` beta and any earlier user profiles beta leave both fields out and make the `enforcement_status[]` list filter return a `400`. Remove that beta, but keep any other betas.

With the SDK or the CLI, call `client.user_profiles` (typescript: `client.userProfiles`; csharp, go: `client.UserProfiles`; java: `client.userProfiles()`; php: `$client->userProfiles`; cli: `ant user-profiles`; rust: `client.user_profiles()`) instead of `client.beta.user_profiles` (typescript: `client.beta.userProfiles`; csharp, go: `client.Beta.UserProfiles`; java: `client.beta().userProfiles()`; php: `$client->beta->userProfiles`; cli: `ant beta:user-profiles`; rust: `client.beta().user_profiles()`). Some releases of the beta namespace add a user profiles beta to the header on their own.

### If you use Claude Platform on AWS

On [Claude Platform on AWS](https://platform.claude.com/docs/en/build-with-claude/claude-platform-on-aws), don’t rely on the enforcement fields to report actions. A user profile there can show an open action, or it can show `unrestricted` and an empty `enforcement_actions` while one is open.