---
title: Offer zero data retention to your end customers
url: https://platform.claude.com/docs/en/manage-claude/user-profiles/offer-zero-data-retention
description: Accept the terms, check which end customers are eligible, and split traffic into workspaces so you can offer them zero data retention (ZDR).
---

Some companies can offer [zero data retention (ZDR)](https://platform.claude.com/docs/en/manage-claude/api-and-data-retention#zero-data-retention-zdr-scope) to their customers (“end customers”) on [certain models](https://platform.claude.com/docs/en/manage-claude/api-and-data-retention#model-specific-data-retention-requirements). To offer it in [promptable offerings](https://platform.claude.com/docs/en/manage-claude/user-profiles/promptable-offerings), you must accept terms and check which end customers are eligible.

<Where cloud="claude" label="Claude Platform">

On Claude Platform, ZDR applies to a workspace. For the steps, see [Set up ZDR for your end customers](https://platform.claude.com/docs/en/manage-claude/user-profiles/offer-zero-data-retention#set-up-zdr).

</Where>

<Where cloud="aws gcp" label="Claude Platform on AWS or Claude Models on Google Cloud (Anthropic managed)">

On Claude Platform on AWS and Claude Models on Google Cloud (Anthropic managed), ZDR applies to a workspace. For the steps, see [Set up ZDR for your end customers](https://platform.claude.com/docs/en/manage-claude/user-profiles/offer-zero-data-retention#set-up-zdr).

</Where>

<Where cloud="aws_bedrock" label="Amazon Bedrock">

On Amazon Bedrock, ZDR applies to a whole AWS account. For the steps, see [Set up ZDR for your end customers](https://platform.claude.com/docs/en/manage-claude/user-profiles/offer-zero-data-retention#set-up-zdr).

</Where>

<Where cloud="google_vertex_ai" label="Claude Models on Google Cloud (Google managed)">

On Claude Models on Google Cloud (Google managed), ZDR can cover a whole Google Cloud project. For the steps, see [Set up ZDR for your end customers](https://platform.claude.com/docs/en/manage-claude/user-profiles/offer-zero-data-retention#set-up-zdr).

</Where>

If Anthropic told you that your end customers apply to Anthropic directly, follow [Let end customers apply for zero data retention](https://platform.claude.com/docs/en/manage-claude/user-profiles/end-customer-applications) instead.

Complete the steps on this page before you offer an end customer ZDR on these models. If Anthropic has given you a later date for a specific model, complete them for that model by that date instead. You might need to accept the terms before that date.

## When to offer ZDR

Offer ZDR to eligible end customers when you run their requests on [models that require data retention](https://platform.claude.com/docs/en/manage-claude/api-and-data-retention#model-specific-data-retention-requirements). To find out whether your company can offer it, start with [Set up ZDR for your end customers](https://platform.claude.com/docs/en/manage-claude/user-profiles/offer-zero-data-retention#set-up-zdr).

If the people who use your product can’t direct or prompt the model, first [check whether you need the terms](https://platform.claude.com/docs/en/manage-claude/user-profiles/check-eligibility#if-your-end-users-cant-prompt-the-model).

## How offering ZDR works

On the models that your terms cover, offer ZDR only to eligible business customers. Not all end customers are eligible, and having user profiles doesn’t make them eligible.

For those models, you [separate requests into two groups](https://platform.claude.com/docs/en/manage-claude/user-profiles/check-eligibility#separate-eligible-traffic), such as with a workspace for each:

| End customers | Data retention for their requests |
| ----- | ----- |
| Eligible | ZDR |
| Not eligible | Standard |

If an end customer serves Claude to their own customers, only their internal use can get ZDR.

## Before you begin

To offer ZDR, you need the following. You can get the terms before you finish setting up the first two.

* **An organization for end-customer traffic:** To find out whether your own usage needs a separate organization, see [Separate eligible traffic](https://platform.claude.com/docs/en/manage-claude/user-profiles/check-eligibility#separate-eligible-traffic).
* **User profile IDs on requests:** Send a user profile ID on requests for the end customers you offer ZDR to. To do that, [create user profiles and attribute requests](https://platform.claude.com/docs/en/manage-claude/user-profiles/attribute-requests), then [check your traffic](https://platform.claude.com/docs/en/manage-claude/user-profiles/attribute-requests#check-your-traffic). On a cloud platform, check [what to link first](https://platform.claude.com/docs/en/manage-claude/user-profiles/platforms).
* **An admin who can accept the terms:** Find out [who can accept the terms](https://platform.claude.com/docs/en/manage-claude/user-profiles/check-eligibility#accept-the-terms) and how to open the Verification Portal.

## Set up ZDR for your end customers

<Where cloud="claude aws gcp google_vertex_ai" label="Claude Platform or Claude Platform on AWS or Claude Models on Google Cloud (Anthropic managed) or Claude Models on Google Cloud (Google managed)">

Follow these steps to accept the terms, mark eligible end customers, and move their traffic to a workspace with ZDR:

<Steps>
  <Step title="Get the terms">
    If you accepted ZDR terms earlier, ask your account team whether you need to accept new ones. Then, look under **Platform Zero Data Retention terms** in the [Verification Portal](https://portal.anthropic.com/programs/platform-terms) for terms that cover your end customers’ traffic. For an organization on Claude Models on Google Cloud (Anthropic managed) or Claude Platform on AWS, [open the portal from the Claude Console](https://platform.claude.com/docs/en/manage-claude/user-profiles/check-eligibility#accept-the-terms).

    If the portal doesn’t show the terms, ask your account team whether you can offer ZDR, which terms apply, and how to accept them. If you don’t have an account team, ask the [Anthropic sales team](https://claude.com/contact-sales).

    On any cloud platform, contact your Anthropic account team before you accept, because they might need to set up access. Don’t assume that ZDR is on there until they confirm it. On Amazon Bedrock, Claude Models on Google Cloud (Google managed), and Microsoft Foundry, ZDR can cover the whole account, project, or subscription.
  </Step>

  <Step title="Accept the terms">
    <Warning>
      With [Legacy ZDR](https://platform.claude.com/docs/en/manage-claude/api-and-data-retention#zero-data-retention-zdr-scope), accepting the terms in the portal turns on access with ZDR to the models that your terms cover. Access covers every workspace without 30-day retention in the organizations that serve your end customers. Before you accept, read [Separate eligible traffic](https://platform.claude.com/docs/en/manage-claude/user-profiles/check-eligibility#separate-eligible-traffic).
    </Warning>

    On Claude Models on Google Cloud (Google managed), accepting can also give ZDR to a whole linked project: see [Keep ZDR off a Google Cloud project](https://platform.claude.com/docs/en/manage-claude/user-profiles/check-eligibility#keep-zdr-off-a-google-cloud-project).

    Have an [admin accept the terms](https://platform.claude.com/docs/en/manage-claude/user-profiles/check-eligibility#accept-the-terms). If you offer ZDR from more than one organization, where to accept depends on whether [your organizations are linked](https://platform.claude.com/docs/en/manage-claude/user-profiles/check-eligibility#linked-organizations) in the portal:

    * **Linked:** Accept once in an organization on the Claude API. That covers every linked organization set to **Customer use**, except HIPAA-ready ones.
    * **Not linked:** Decide whether to keep them separate, because you can’t undo a link yourself. To keep them separate, accept in each one. Otherwise, [check for reasons to wait](https://platform.claude.com/docs/en/manage-claude/linked-cloud-accounts/setup#check-first), [link your organizations](https://portal.anthropic.com/linked-accounts), and accept once.
  </Step>

  <Step title="Check eligibility and move traffic">
    Follow [Check which end customers are eligible](https://platform.claude.com/docs/en/manage-claude/user-profiles/check-eligibility) to check eligibility, mark eligible end customers, and move their traffic.

    Don’t tell end customers that ZDR applies until access is on and you’ve recorded that they’re eligible, marked them, and moved their traffic.
  </Step>
</Steps>

</Where>

<Where cloud="aws_bedrock" label="Amazon Bedrock">

Set up ZDR for each AWS account that serves your end customers.

If Anthropic told you that your end customers apply to Anthropic directly, they’re eligible only after Anthropic approves them. Instead of checking eligibility yourself, [send each end customer an enrollment link and check for approval](https://platform.claude.com/docs/en/manage-claude/user-profiles/end-customer-applications#create-user-profiles).

If you already accepted the version of the terms that the Verification Portal shows, you don’t need to accept them again. AWS might also have turned on ZDR for some of your accounts. Ask your Anthropic account team which ones have it:

* **Accounts with ZDR:** You don’t need to opt in. [Check which end customers are eligible](https://platform.claude.com/docs/en/manage-claude/user-profiles/check-eligibility), and move all other traffic to an account without ZDR. Then, go on with **Check the models and set the retention mode**.
* **Other accounts:** Start with **Request access in AWS**, even if you already linked the account in the Verification Portal.

Before you start, do the following:

* **Ask your Anthropic account team:** Tell them which AWS accounts you plan to use and which of those serve Claude Fable. If one does, wait for their answer before you opt it in. Ask whether you can offer ZDR and whether terms that you accepted earlier cover it.
* **Choose the AWS accounts:** After you opt an account in, ZDR covers everything that it sends to the models in AWS’s program. The program might not include every model that your terms cover. You check that in **Check the models and set the retention mode**. [Use another account](https://platform.claude.com/docs/en/manage-claude/user-profiles/check-eligibility#separate-eligible-traffic) for end customers who aren’t eligible and for your company’s own usage, and don’t opt that account in here. If an account already serves end customers with [Enterprise Frontier Safeguards](https://platform.claude.com/docs/en/manage-claude/enterprise-frontier-safeguards/platforms-amazon-bedrock), choose a different account for ZDR.
* **Create an organization if you don’t have one:** Your company might have no Anthropic organization if it uses Claude only through Amazon Bedrock. In that case, have the admin create a free account in the [Verification Portal](https://portal.anthropic.com) before you request access. The admin selects **Company or organization**. Later, you create your user profiles in that organization.
* **Choose the Anthropic organization:** Use the organization on the Claude API that holds your user profiles, because you can’t unlink an AWS account yourself. If your user profiles are on Claude Platform on AWS, ask your Anthropic account team how to get ZDR.
* **Check for Legacy ZDR:** If that organization has [Legacy ZDR](https://platform.claude.com/docs/en/manage-claude/api-and-data-retention#zero-data-retention-zdr-scope) and also serves end customers on Claude Platform, accepting the terms turns on ZDR there too. It covers every workspace without 30-day retention. [Separate that traffic](https://platform.claude.com/docs/en/manage-claude/user-profiles/check-eligibility#separate-eligible-traffic) first.
* **Have the admin ready:** After AWS opens the Verification Portal, an [admin who can accept the terms](https://platform.claude.com/docs/en/manage-claude/user-profiles/check-eligibility#accept-the-terms) has 10 minutes to link the account in that browser. If the admin is someone else, use the AWS CLI in the first step. It gives you a link to send them.

<Steps>
  <Step title="Request access in AWS">
    Do this once for each account, not in every region, when the admin is ready. Use the AWS CLI if the admin is someone else, if the console doesn’t let you request access, or if you have many accounts.

    <Tabs>
      <Tab title="Amazon Bedrock console">
        Sign in to the AWS account that you’re setting up. In the Amazon Bedrock console, open [**Trusted access programs**](https://us-east-1.console.aws.amazon.com/bedrock-runtime/trusted-access-programs), and then:

        1. On the **Zero Data Retention for Platforms** card, click **Request access**.
        2. Click **Generate token**, copy the application token, and click **Continue to Anthropic**. AWS opens the Anthropic Verification Portal.
        3. When the portal asks for the application token, paste it and click **Continue**.

        If the page doesn’t show this program or the **Request access** button, use the AWS CLI.
      </Tab>

      <Tab title="AWS CLI">
        You need the AWS CLI 2.42.0 or later. You also need a role in the account that can run the following commands. The role must have the `sts:GetWebIdentityToken` and `sts:TagGetWebIdentityToken` permissions. Your AWS session must have at least one hour left, so use a role that allows sessions longer than an hour. For details, see [AWS’s guide to trusted access programs](https://docs.aws.amazon.com/bedrock/latest/userguide/trusted-access-programs.html).

        1. Turn on outbound identity federation in the account, which lets AWS confirm to Anthropic that the account is yours. If AWS returns a `FeatureEnabled` error, it’s already on.

           ```bash
           aws iam enable-outbound-web-identity-federation
           ```

        2. Request access. The response includes an `applicationToken`. If AWS returns a `ResourceNotFoundException`, it doesn’t offer the program to this account. Send the AWS account ID to your Anthropic account team.

           ```bash
           aws bedrock start-trusted-access-program-account-application \
             --program-identifier anthropic-zdr-platform \
             --region us-east-1
           ```

        3. Put the token in this link and send the link to the admin as a secret. It works for an hour. Also send the AWS account ID, the organization to sign in to, and the instructions in the next step.

           ```text wrap
           https://portal.anthropic.com/partner-login/aws#applicationToken=<application token>
           ```
      </Tab>
    </Tabs>
  </Step>

  <Step title="Link the account and accept the terms">
    After the Verification Portal opens, the admin does the following within 10 minutes:

    1. Sign in to the organization that you chose, even if the browser is already signed in.
    2. Link the AWS account, even if it’s already linked to this organization. If the portal asks what the account is used for, choose **Customer use**.
    3. Accept the **Platform Zero Data Retention terms**. If your company has already accepted them, linking the account is enough.

    If something goes wrong, find your case:

    * **The 10 minutes ran out:** Request access in AWS again.
    * **The account is linked to another organization:** If that organization holds your user profiles, request access in AWS again and sign in to it. Otherwise, contact your Anthropic account team.
    * **The portal doesn’t show the terms:** Contact your Anthropic account team.
  </Step>

  <Step title="Check and mark your end customers">
    Follow [Check which end customers are eligible](https://platform.claude.com/docs/en/manage-claude/user-profiles/check-eligibility) to get the list and mark each eligible end customer. Then, move the traffic of everyone else out of the account.
  </Step>

  <Step title="Opt in">
    Opt in only after all traffic that isn’t eligible has left the account. First, wait until Anthropic approves the AWS account. The approval is about your AWS account, not about your end customers. It can take a few minutes after you accept the terms. If it takes more than an hour, contact your Anthropic account team.

    <Tabs>
      <Tab title="Amazon Bedrock console">
        In the same AWS account, go back to [**Trusted access programs**](https://us-east-1.console.aws.amazon.com/bedrock-runtime/trusted-access-programs). Once Anthropic approves the account, the card shows **Opt in**. Click it, and click **Opt in** again to confirm. If the page doesn’t show the button, use the AWS CLI.
      </Tab>

      <Tab title="AWS CLI">
        1. Check that the status is `eligible`:

           ```bash
           aws bedrock get-trusted-access-program \
             --program-identifier anthropic-zdr-platform \
             --region us-east-1
           ```

        2. Opt in. The account is opted in when the status is `enabled`:

           ```bash
           aws bedrock put-trusted-access-program-account-enrollment \
             --program-identifier anthropic-zdr-platform \
             --opt-in enabled \
             --region us-east-1
           ```
      </Tab>
    </Tabs>
  </Step>

  <Step title="Check the models and set the retention mode">
    Do this in each AWS region that you use, and only in accounts that have ZDR. If you set up the account or a project for [Enterprise Frontier Safeguards](https://platform.claude.com/docs/en/manage-claude/enterprise-frontier-safeguards/platforms-amazon-bedrock), ask your Anthropic account team before you change its mode.

    In this step, you set the account’s retention mode to `none`, so that Amazon Bedrock blocks any model that would store requests or responses. Check your models first:

    * **If the account or project serves Claude Fable:** Don’t change the mode, because `none` can block Claude Fable. Contact your Anthropic account team instead.

    * **For every other model that you use:** Send the request under “Check a model’s effective mode and allowed modes” in [AWS’s data retention guide](https://docs.aws.amazon.com/bedrock/latest/userguide/data-retention.html). Only the `bedrock-mantle` endpoint has this request.

      * If `allowed_modes` includes `none`, your account can use the model with ZDR. If it doesn’t, don’t change the mode, and contact your Anthropic account team.
      * If the request doesn’t find the model, Amazon Bedrock might offer it only on the `bedrock-runtime` endpoint. You test it after you set the mode.

    Then, set the mode:

    1. Note the current mode, so that you can set it again. On `bedrock-runtime`, this command shows it:

       ```bash
       aws bedrock get-account-data-retention --region us-east-1
       ```

    2. Set the mode to `none`. Each endpoint has its own setting:

       * **`bedrock-runtime`:**

         ```bash
         aws bedrock put-account-data-retention --mode none --region us-east-1
         ```

       * **`bedrock-mantle`:** Send the request under “Set account-wide data retention in a specific Region” in the same guide, with the mode `none`. A mode that you set on a project overrides the account’s mode, so change each project that has its own.

    3. Send a test request to each model that the check didn’t find. If Amazon Bedrock answers, your account can use the model with ZDR. If it returns a `ValidationException` about the retention mode, set the earlier mode again and contact your Anthropic account team.
  </Step>

  <Step title="Confirm access and send traffic">
    Ask your Anthropic account team to confirm that ZDR is on. Then, move the traffic of eligible end customers to the account, with each one’s [user profile ID in the request body](https://platform.claude.com/docs/en/manage-claude/user-profiles/platforms#send-the-id-on-amazon-bedrock). Don’t tell end customers that ZDR applies before that.
  </Step>
</Steps>

</Where>

## Considerations

Keep these points about user profiles in mind:

* **What ZDR doesn’t cover:** ZDR doesn’t cover the user profiles themselves. For what Anthropic does with them, see [What a user profile contains and how Anthropic uses it](https://platform.claude.com/docs/en/manage-claude/user-profiles/how-user-profiles-work#what-a-profile-contains-and-how-anthropic-uses-it).
* **What doesn’t need the terms:** You can create user profiles and send their IDs without the terms.
* **End customers who aren’t eligible:** To find out whether their requests need a user profile ID, see [when to use user profiles](https://platform.claude.com/docs/en/manage-claude/user-profiles/how-user-profiles-work#when-to-use-it).

## Related topics

<CardGroup cols={2}>
  <Card title="Check which end customers are eligible" href="https://platform.claude.com/docs/en/manage-claude/user-profiles/check-eligibility">
    Check eligibility, separate traffic, and mark eligible end customers.
  </Card>

  <Card title="Use user profiles on a cloud platform" href="https://platform.claude.com/docs/en/manage-claude/user-profiles/platforms">
    Find where to create user profiles, what to link, and where the ID goes.
  </Card>
</CardGroup>