---
title: Promptable and non-promptable offerings
url: https://platform.claude.com/docs/en/manage-claude/user-profiles/promptable-offerings
description: Classify an offering as promptable or non-promptable before you serve end customers with Enterprise Frontier Safeguards or zero data retention.
---

A promptable offering lets your own customers (“end customers”) give Claude open-ended instructions and get open-ended output. A non-promptable offering reliably limits the instructions, the output, or both. If you offered [Enterprise Frontier Safeguards (EFS)](https://platform.claude.com/docs/en/manage-claude/enterprise-frontier-safeguards/overview) on Claude Platform through a coding assistant and a fraud check, the difference would set who each one could serve. With EFS, the promptable coding assistant could serve only [eligible end customers](https://platform.claude.com/docs/en/manage-claude/enterprise-frontier-safeguards/platforms#confirm-eligibility), and the non-promptable fraud check could serve others too.

## When promptable offerings affect you

The difference between promptable and non-promptable offerings matters when you offer your own customers EFS or, on [certain models](https://platform.claude.com/docs/en/manage-claude/api-and-data-retention#model-specific-data-retention-requirements), zero data retention (ZDR). It matters most if you:

* Want to serve end customers who aren’t eligible
* Have a product that uses Claude in more than one way, such as a recap and a chat
* Plan to change what end customers can enter or see

## How promptable offerings work

In a promptable offering, end customers have something close to general API access to Claude and decide what it’s used for. That’s why each of them has to be [eligible for EFS](https://platform.claude.com/docs/en/manage-claude/enterprise-frontier-safeguards/platforms#confirm-eligibility) when you first serve them with EFS. The same rule applies to [eligibility for ZDR](https://platform.claude.com/docs/en/manage-claude/user-profiles/check-eligibility). You can still serve other end customers with standard data retention and human review, as described in [Covered models](https://support.claude.com/en/articles/15425695-covered-models).

In a non-promptable offering, your product determines what Claude can be used for. Who has to be eligible depends on what you offer and where:

* **EFS on Claude Platform:** You can serve all of the offering’s end customers. Only those who [store their own safety data](https://platform.claude.com/docs/en/manage-claude/enterprise-frontier-safeguards/platforms-customer-bucket) and [review their own Safety Cases](https://platform.claude.com/docs/en/manage-claude/enterprise-frontier-safeguards/flagged-cases) have to be eligible.
* **EFS on a cloud platform, including Claude Platform on AWS:** Start with the [requirements for each kind of offering](https://platform.claude.com/docs/en/manage-claude/user-profiles/promptable-offerings/requirements).
* **ZDR:** Ask your account team [how the eligibility check applies](https://platform.claude.com/docs/en/manage-claude/user-profiles/check-eligibility#if-your-end-users-cant-prompt-the-model).

![Four offerings, and whether each one limits the instructions to Claude, the output from Claude, or both](https://platform.claude.com/docs/images/promptable-offerings-limits.svg)

In each offering, instructions go to Claude and output comes back. A coding assistant is promptable: people ask for anything and get the code Claude writes. Three offerings are non-promptable. A meeting recap limits the instructions: you write them, and people get a summary. A shopping assistant limits the output: people ask in their own words and get only your listings. A fraud check limits both: people make a purchase and see “approved” or “declined.”

An offering’s classification sets which end customers you can serve and how many [user profiles](https://platform.claude.com/docs/en/manage-claude/user-profiles) you need. [Requirements for promptable and non-promptable offerings](https://platform.claude.com/docs/en/manage-claude/user-profiles/promptable-offerings/requirements) has the rules for EFS.

## Classify an offering

Classify each offering in a product separately. If a product has a fixed recap and an open chat, the chat is promptable even though the recap isn’t.

To find out whether an offering is promptable, ask two questions about what an end customer can do in the offering:

<Steps>
  <Step title="Can they tell Claude what to do in their own words?">
    * **Yes, instructions are open-ended:** They can type their own requests, even if your product adds a system prompt.
    * **No, instructions are limited:** They click a button, pick an option, or supply content, and only you write the instructions.
  </Step>

  <Step title="Can they get back whatever they ask for?">
    * **Yes, output is open-ended:** They can get Claude to produce almost anything, such as code, essays, or a video of any scene.
    * **No, output is limited:** They get only what your product allows, such as listings from your catalog or answers about their own bookings.
  </Step>
</Steps>

The two answers give the offering’s classification:

* **Yes to both:** The offering is promptable.
* **No to one or both:** The offering is non-promptable. A “no” counts only if your product enforces it.

A system prompt alone isn’t enough. Your product needs [guardrails that make an offering non-promptable](https://platform.claude.com/docs/en/manage-claude/user-profiles/promptable-offerings/guardrails).

An assistant that covers only one field, such as legal research, is still promptable if end customers can ask in their own words and get Claude’s answers as written.

If you aren’t sure, contact your Anthropic account team before you go live. Describe what end customers can enter, what they see, and how you enforce the limit. Until you have an answer, treat the offering as promptable.

## Considerations

* **Product changes:** Classify an offering again before you make any of these changes:

  * Add a chat box, a custom instructions field, or an API
  * Show Claude’s output where you used to show only your own data
  * Let people edit or extend a result by prompting
  * Accept a new kind of content, such as links or file uploads

* **Usage Policy:** The [Usage Policy](https://www.anthropic.com/legal/aup) applies to every offering, promptable or not.

## Reference

<CardGroup cols={2}>
  <Card title="Examples of promptable and non-promptable offerings" icon="table" href="https://platform.claude.com/docs/en/manage-claude/user-profiles/promptable-offerings/examples">
    Typical offerings of each kind.
  </Card>

  <Card title="Guardrails that make an offering non-promptable" icon="shield" href="https://platform.claude.com/docs/en/manage-claude/user-profiles/promptable-offerings/guardrails">
    Enforce the limits of a non-promptable offering.
  </Card>
</CardGroup>

## Related topics

<CardGroup cols={2}>
  <Card title="Requirements for promptable and non-promptable offerings" icon="list" href="https://platform.claude.com/docs/en/manage-claude/user-profiles/promptable-offerings/requirements">
    What each classification requires.
  </Card>
</CardGroup>