---
title: Requirements for promptable and non-promptable offerings
url: https://platform.claude.com/docs/en/manage-claude/user-profiles/promptable-offerings/requirements
description: Which end customers each kind of offering can serve, how many user profiles each kind needs, and the organization rule that applies to both.
---

These requirements apply when you offer [Enterprise Frontier Safeguards (EFS)](https://platform.claude.com/docs/en/manage-claude/enterprise-frontier-safeguards/overview) to your own customers (“end customers”). Most depend on whether an offering is promptable, as [Promptable and non-promptable offerings](https://platform.claude.com/docs/en/manage-claude/user-profiles/promptable-offerings) explains. For zero data retention (ZDR), start with [Check which end customers are eligible](https://platform.claude.com/docs/en/manage-claude/user-profiles/check-eligibility) instead.

For a non-promptable offering on a [cloud platform](https://platform.claude.com/docs/en/manage-claude/user-profiles/platforms), including Claude Platform on AWS, ask your account team which requirements apply before you create any user profiles. [EFS availability](https://platform.claude.com/docs/en/manage-claude/enterprise-frontier-safeguards/platforms#availability) says where to start on your platform.

## End customers you can serve

For each offering, the classification sets which end customers you can serve with EFS:

* **Promptable:** You can serve only [eligible end customers](https://platform.claude.com/docs/en/manage-claude/enterprise-frontier-safeguards/platforms#confirm-eligibility). They have to be eligible when you first serve them.
* **Non-promptable:** On Claude Platform, you can serve all of the offering’s end customers. Only those who [store their own safety data](https://platform.claude.com/docs/en/manage-claude/enterprise-frontier-safeguards/platforms-customer-bucket) and [review their own Safety Cases](https://platform.claude.com/docs/en/manage-claude/enterprise-frontier-safeguards/flagged-cases) must be eligible.

You can still serve a promptable offering’s [other end customers](https://platform.claude.com/docs/en/manage-claude/enterprise-frontier-safeguards/platforms#other-customers) with standard data retention and human review, as described in [Covered models](https://support.claude.com/en/articles/15425695-covered-models).

## User profiles

For each offering, the classification sets how many [user profiles](https://platform.claude.com/docs/en/manage-claude/user-profiles) you need:

* **Promptable:** Use a single user profile for each end customer, or [two if they serve Claude to their own customers](https://platform.claude.com/docs/en/manage-claude/enterprise-frontier-safeguards/platforms-eligibility-rules#customers-who-serve-claude).
* **Non-promptable:** On Claude Platform, [one user profile](https://platform.claude.com/docs/en/manage-claude/enterprise-frontier-safeguards/platforms-whole-application) marked as non-promptable can cover all of the offering’s end customers except those who [must be eligible](https://platform.claude.com/docs/en/manage-claude/user-profiles/promptable-offerings/requirements#end-customers). Create a separate user profile for each of those.

A [restriction or ban](https://platform.claude.com/docs/en/manage-claude/user-profiles/how-user-profiles-work) on a shared user profile affects every end customer it covers. Don’t send a promptable offering’s traffic under a shared user profile, even if one product has both kinds of offering.

An end customer’s user profile shouldn’t change. If you need to change it, don’t change it more than once in any 30-day period.

[Create user profiles and attribute requests](https://platform.claude.com/docs/en/manage-claude/user-profiles/attribute-requests) shows how to send a user profile’s ID on each request.

## Organization

Use an external organization to serve all of your end customers. Keep it separate from the organization that you use internally. Promptable and non-promptable offerings can share the external organization.

In these cases, serve your end customers from a separate project or account instead. Both kinds of offering can share it:

* **Claude Models on Google Cloud (Google managed):** A separate project
* **Amazon Bedrock:** A separate account

[Use user profiles on a cloud platform](https://platform.claude.com/docs/en/manage-claude/user-profiles/platforms) covers where to create user profiles in these cases.

## Reference

<CardGroup cols={2}>
  <Card title="Examples of promptable and non-promptable offerings" icon="table" href="https://platform.claude.com/docs/en/manage-claude/user-profiles/promptable-offerings/examples">
    Typical offerings of each kind.
  </Card>

  <Card title="Guardrails that make an offering non-promptable" icon="shield" href="https://platform.claude.com/docs/en/manage-claude/user-profiles/promptable-offerings/guardrails">
    Enforce the limits of a non-promptable offering.
  </Card>
</CardGroup>