---
title: Use user profiles on a cloud platform
url: https://platform.claude.com/docs/en/manage-claude/user-profiles/platforms
description: Where to create user profiles, what to link first, and how to send a user profile ID on each cloud platform that offers Claude.
---

If you use Claude through a cloud platform, setting up user profiles depends on that platform. The platform determines which organization holds your user profiles, what you link to that organization first, and where each request carries a user profile’s ID. For what user profiles do and whether you need them, see [How user profiles work](https://platform.claude.com/docs/en/manage-claude/user-profiles/how-user-profiles-work). For who gets a user profile and how to create one, see [Create user profiles and attribute requests](https://platform.claude.com/docs/en/manage-claude/user-profiles/attribute-requests).

To have Claude Code add user profiles to your code, see the `/claude-api user-profiles` subcommand in [Create user profiles and attribute requests](https://platform.claude.com/docs/en/manage-claude/user-profiles/attribute-requests). The code it writes puts each user profile ID where this page says, but the subcommand doesn’t link accounts, projects, or organizations for you.

## Which organization holds your user profiles

On Amazon Bedrock, Claude Models on Google Cloud (Google managed), and Microsoft Foundry, you create user profiles in an Anthropic organization on another platform. This is usually the Claude API. That organization’s credentials are only for managing user profiles, and your requests to Claude still use your cloud platform’s credentials. Each platform’s section says which organizations work.

On these three platforms, if you also serve end customers on the Claude API, create every user profile in the organization that serves them there. Don’t create user profiles in a new organization for each platform. If you have a separate organization for your own usage, don’t create them there either. Each end customer then has one user profile and one ID across the Claude API and these platforms.

On Claude Models on Google Cloud (Google managed) and Amazon Bedrock, either [access type](https://platform.claude.com/docs/en/manage-claude/user-profiles/attribute-requests#decide-who-gets-a-profile) works: `application` or `passthrough`.

Pick the organization carefully before you link anything to it, because you can’t unlink an account or project yourself. For the limits on links, see [If you need to move or add a link](https://platform.claude.com/docs/en/manage-claude/user-profiles/platforms#if-you-need-to-move-or-add-a-link).

If you offer end customers zero data retention (ZDR), [plan how to separate traffic](https://platform.claude.com/docs/en/manage-claude/user-profiles/check-eligibility#separate-eligible-traffic) with your Anthropic account team before you link anything.

## If you use Amazon Bedrock

* **Where you create user profiles:** In an organization on the Claude API, unless you [create them on Claude Platform on AWS instead](https://platform.claude.com/docs/en/manage-claude/user-profiles/platforms#if-you-create-profiles-on-claude-platform-on-aws).
* **What you link first:** Each AWS account that sends user profile IDs to Amazon Bedrock. Link each one to the organization that creates your user profiles. If you want [Enterprise Frontier Safeguards](https://platform.claude.com/docs/en/manage-claude/enterprise-frontier-safeguards/overview) or ZDR for an account, always start its link from AWS. Ask your Anthropic account team how. For ZDR, see [Set up ZDR for your end customers](https://platform.claude.com/docs/en/manage-claude/user-profiles/offer-zero-data-retention?cloud=aws_bedrock#set-up-zdr). For any other account, [link it from the Verification Portal](https://platform.claude.com/docs/en/manage-claude/user-profiles-verification-portal#link-an-aws-account-or-google-cloud-project). Then, tell your account team which accounts you linked.
* **Where the ID goes:** [In the request body](https://platform.claude.com/docs/en/manage-claude/user-profiles/platforms#send-the-id-on-amazon-bedrock), on the [requests that can carry it](https://platform.claude.com/docs/en/manage-claude/user-profiles/platforms#amazon-bedrock-models).

### Requests that can carry a user profile ID

User profiles work on [Claude in Amazon Bedrock (`bedrock-mantle`)](https://platform.claude.com/docs/en/build-with-claude/claude-in-amazon-bedrock). On [Claude on Amazon Bedrock (`bedrock-runtime`)](https://platform.claude.com/docs/en/build-with-claude/claude-on-amazon-bedrock-legacy), they work with the Messages API, `InvokeModel`, and `Converse`, including streaming.

Every model accepts a user profile ID except Claude Opus 4.1. Leave the ID out of requests for that model, because a request that carries it can fail with a `400`. Leave it out of batch inference jobs as well. Requests without the ID aren’t attributed to an end customer.

### Send the ID in the request body

Amazon Bedrock doesn’t read the `anthropic-user-profile-id` header, so a request that carries the ID only in the header isn’t attributed. Don’t rely on an error to catch this. The SDK client for the Claude API puts the ID in the header, so don’t use that client here.

Send the ID in a top-level `user_profile_id` field. The [latest SDK client for `bedrock-mantle`](https://platform.claude.com/docs/en/build-with-claude/claude-in-amazon-bedrock#install-an-sdk) puts it there for you:

<CodeGroup exclude="shell:CLI">
  ```bash cURL
  curl https://bedrock-mantle.us-east-1.api.aws/anthropic/v1/messages \
    --aws-sigv4 "aws:amz:us-east-1:bedrock-mantle" \
    -u "$AWS_ACCESS_KEY_ID:$AWS_SECRET_ACCESS_KEY" \
    -H "x-amz-security-token: $AWS_SESSION_TOKEN" \
    -H "content-type: application/json" \
    -H "anthropic-version: 2026-10-21" \
    -d '{
      "model": "anthropic.claude-opus-5-5",
      "max_tokens": 1024,
      "user_profile_id": "uprof_011CZkZCu8hGbp5mYRQgUmz9",
      "messages": [{"role": "user", "content": "Hello, Claude"}]
    }'
  ```

  <CodeGroupItem language="CLI">
    The `ant` CLI doesn’t sign requests for the `bedrock-mantle` endpoint. Use cURL or the SDK.
  </CodeGroupItem>

  ```python Python
  from anthropic import AnthropicBedrockMantle

  client = AnthropicBedrockMantle(aws_region="us-east-1")

  message = client.messages.create(
      model="anthropic.claude-opus-5-5",
      max_tokens=1024,
      messages=[{"role": "user", "content": "Hello, Claude"}],
      user_profile_id="uprof_011CZkZCu8hGbp5mYRQgUmz9",
  )

  print(message)
  ```

  ```typescript TypeScript
  import { AnthropicBedrockMantle } from "@anthropic-ai/bedrock-sdk";

  const client = new AnthropicBedrockMantle({ awsRegion: "us-east-1" });

  const message = await client.messages.create({
    model: "anthropic.claude-opus-5-5",
    max_tokens: 1024,
    messages: [{ role: "user", content: "Hello, Claude" }],
    user_profile_id: "uprof_011CZkZCu8hGbp5mYRQgUmz9"
  });

  console.log(message);
  ```

  ```csharp C#
  using Anthropic.Bedrock;
  using Anthropic.Models.Messages;

  var client = new AnthropicBedrockMantleClient(new() { AwsRegion = "us-east-1" });

  var message = await client.Messages.Create(new()
  {
      Model = "anthropic.claude-opus-5-5",
      MaxTokens = 1024,
      Messages = [new UserMessageParam { Content = "Hello, Claude" }],
      UserProfileID = "uprof_011CZkZCu8hGbp5mYRQgUmz9",
  });

  Console.WriteLine(message);
  ```

  ```go Go
  import (
  	"context"
  	"fmt"
  	"log"

  	"github.com/anthropics/anthropic-sdk-go/v2"
  	"github.com/anthropics/anthropic-sdk-go/v2/bedrock"
  )

  func main() {
  	client, err := bedrock.NewMantleClient(
  		context.Background(),
  		bedrock.MantleClientConfig{AWSRegion: "us-east-1"},
  	)
  	if err != nil {
  		log.Fatal(err)
  	}

  	message, err := client.Messages.New(context.Background(), anthropic.MessageNewParams{
  		Model:     "anthropic.claude-opus-5-5",
  		MaxTokens: 1024,
  		Messages: []anthropic.MessageParam{
  			anthropic.NewUserMessage(anthropic.NewTextBlock("Hello, Claude")),
  		},
  		UserProfileID: anthropic.String("uprof_011CZkZCu8hGbp5mYRQgUmz9"),
  	})
  	if err != nil {
  		log.Fatal(err)
  	}

  	fmt.Println(message.RawJSON())
  }
  ```

  ```java Java
  import com.anthropic.bedrock.backends.BedrockMantleBackend;
  import com.anthropic.client.AnthropicClient;
  import com.anthropic.client.okhttp.AnthropicOkHttpClient;
  import com.anthropic.models.messages.MessageCreateParams;
  import software.amazon.awssdk.regions.Region;

  void main() {
      AnthropicClient client = AnthropicOkHttpClient.builder()
          .backend(BedrockMantleBackend.builder()
              .region(Region.US_EAST_1)
              .fromEnv()
              .build())
          .build();

      var params = MessageCreateParams.builder()
          .model("anthropic.claude-opus-5-5")
          .maxTokens(1024L)
          .addUserMessage("Hello, Claude")
          .userProfileId("uprof_011CZkZCu8hGbp5mYRQgUmz9")
          .build();
      var message = client.messages().create(params);

      IO.println(message);
  }
  ```

  ```php PHP
  use Anthropic\Bedrock\MantleClient;

  $client = new MantleClient(awsRegion: 'us-east-1');

  $message = $client->messages->create(
      model: 'anthropic.claude-opus-5-5',
      maxTokens: 1024,
      messages: [['role' => 'user', 'content' => 'Hello, Claude']],
      userProfileID: 'uprof_011CZkZCu8hGbp5mYRQgUmz9',
  );

  echo json_encode($message, JSON_PRETTY_PRINT), PHP_EOL;
  ```

  ```ruby Ruby
  client = Anthropic::BedrockMantleClient.new(aws_region: "us-east-1")

  message = client.messages.create(
    model: "anthropic.claude-opus-5-5",
    max_tokens: 1024,
    messages: [{ role: "user", content: "Hello, Claude" }],
    user_profile_id: "uprof_011CZkZCu8hGbp5mYRQgUmz9"
  )

  puts message
  ```

  ```rust Rust
  use anthropic::{
      platforms::bedrock_mantle,
      types::messages::{MessageCreateParams, MessageParam},
  };

  #[tokio::main]
  async fn main() -> anthropic::Result<()> {
      let client = bedrock_mantle::ClientBuilder::from_env()
          .region("us-east-1")
          .build()?;

      let question = MessageParam::user("Hello, Claude");
      let params = MessageCreateParams::builder()
          .model("anthropic.claude-opus-5-5")
          .max_tokens(1024)
          .messages([question])
          .user_profile_id("uprof_011CZkZCu8hGbp5mYRQgUmz9")
          .build();
      let message = client.messages().create(&params).await?;

      println!("{message:#?}");
      Ok(())
  }
  ```
</CodeGroup>

If you call Amazon Bedrock another way, send the ID as follows:

* **The SDK client for `bedrock-runtime`:** The latest version of `AnthropicBedrock` (csharp: `AnthropicBedrockClient`; go: `bedrock.WithLoadDefaultConfig()`; java: `BedrockBackend`; php: `Bedrock\Client`; ruby: `Anthropic::BedrockClient`; rust: `bedrock::Client`), from the same [SDK package for Amazon Bedrock](https://platform.claude.com/docs/en/build-with-claude/claude-in-amazon-bedrock#install-an-sdk), takes the ID the same way. Before you upgrade, check [which models need an earlier SDK version](https://platform.claude.com/docs/en/build-with-claude/claude-on-amazon-bedrock-legacy). An earlier version leaves the request unattributed unless you [add the ID yourself](https://platform.claude.com/docs/en/manage-claude/user-profiles/platforms#if-you-use-an-earlier-sdk-on-bedrock-runtime).
* **`InvokeModel`:** Put `user_profile_id` at the top level of the body.
* **`Converse`:** Put `user_profile_id` in the body’s `additionalModelRequestFields` object.

## If you use Claude Platform on AWS

* **Where you create user profiles:** In your organization on [Claude Platform on AWS](https://platform.claude.com/docs/en/build-with-claude/claude-platform-on-aws), using that platform’s base URL and authentication. The calling principal needs the [user profile IAM actions](https://platform.claude.com/docs/en/api/claude-platform-on-aws-iam-actions#user-profiles).
* **What you link first:** Nothing, if you create the user profiles in this organization. If another organization created them, see [If a request returns a `400`](https://platform.claude.com/docs/en/manage-claude/user-profiles/attribute-requests#if-a-request-returns-a-400).
* **Where the ID goes:** In the `anthropic-user-profile-id` header, which the SDK’s [user profile argument](https://platform.claude.com/docs/en/manage-claude/user-profiles/attribute-requests#attribute-each-request) sets.
* **Restrictions and bans:** The enforcement fields don’t always report them. For what these fields show, see [Manage user profiles on Claude Platform on AWS](https://platform.claude.com/docs/en/manage-claude/user-profiles/manage-profiles#if-you-use-claude-platform-on-aws).
* **ZDR for end customers:** You accept the **Platform Zero Data Retention terms** in the Verification Portal. See [how to open the portal on your platform](https://platform.claude.com/docs/en/manage-claude/user-profiles/check-eligibility#accept-the-terms).

## If you use Claude Models on Google Cloud (Anthropic managed)

* **Where you create user profiles:** In your organization on [Claude Models on Google Cloud (Anthropic managed)](https://platform.claude.com/docs/en/build-with-claude/claude-models-on-google-cloud/anthropic-managed). Authenticate with Google Cloud credentials, not an API key. Use the latest version of the [SDK client for Claude Models on Google Cloud (Anthropic managed)](https://platform.claude.com/docs/en/build-with-claude/claude-models-on-google-cloud/anthropic-managed#install-an-sdk) or the [organization-level base URL](https://platform.claude.com/docs/en/build-with-claude/claude-models-on-google-cloud/anthropic-managed#making-requests).
* **What you link first:** Nothing, if you create the user profiles in this organization. If another organization created them, see [If a request returns a `400`](https://platform.claude.com/docs/en/manage-claude/user-profiles/attribute-requests#if-a-request-returns-a-400).
* **Where the ID goes:** In the `anthropic-user-profile-id` header, which the SDK’s [user profile argument](https://platform.claude.com/docs/en/manage-claude/user-profiles/attribute-requests#attribute-each-request) sets.
* **ZDR for end customers:** You accept the **Platform Zero Data Retention terms** in the Verification Portal. See [how to open the portal on your platform](https://platform.claude.com/docs/en/manage-claude/user-profiles/check-eligibility#accept-the-terms).

## If you use Claude Models on Google Cloud (Google managed)

* **Where you create user profiles:** In an organization on the Claude API, unless you [create them on Claude Platform on AWS instead](https://platform.claude.com/docs/en/manage-claude/user-profiles/platforms#if-you-create-profiles-on-claude-platform-on-aws).
* **What you link first:** Each Google Cloud project that sends user profile IDs to Claude Models on Google Cloud (Google managed). If you offer ZDR, see [Keep ZDR off a Google Cloud project](https://platform.claude.com/docs/en/manage-claude/user-profiles/check-eligibility#keep-zdr-off-a-google-cloud-project) before you link a project for end customers who aren’t eligible. [Link each project](https://platform.claude.com/docs/en/manage-claude/user-profiles-verification-portal#link-an-aws-account-or-google-cloud-project) to the organization that creates your user profiles. Then, tell your Anthropic account team which projects you linked.
* **Where the ID goes:** In the `anthropic-user-profile-id` header, not in the request body.

With an SDK, use the latest version of the [SDK client for Claude Models on Google Cloud (Google managed)](https://platform.claude.com/docs/en/build-with-claude/claude-models-on-google-cloud/google-managed#install-an-sdk-for-accessing-vertex-ai), which you create with `AnthropicVertex` (csharp: `AnthropicVertexClient`; go: `vertex.WithGoogleAuth()`; java: `VertexBackend`; php: `Anthropic\Vertex\Client`; ruby: `Anthropic::VertexClient`; rust: `vertex::Client`). Pass the ID in its [user profile argument](https://platform.claude.com/docs/en/manage-claude/user-profiles/attribute-requests#attribute-each-request), and the client sends the header.

A new user profile can take a minute or more to reach Claude Models on Google Cloud (Google managed), so create it when the end customer signs up rather than right before their first request.

## If you use Microsoft Foundry

The following details are for deployments of [Claude in Microsoft Foundry](https://platform.claude.com/docs/en/build-with-claude/claude-in-microsoft-foundry) that are [hosted on Anthropic](https://platform.claude.com/docs/en/build-with-claude/claude-in-microsoft-foundry#hosting-options). If your deployment is hosted on Azure, contact your Anthropic account team before you send user profile IDs.

* **Where you create user profiles:** In an organization on the Claude API. The `/v1/user_profiles` endpoints are not available on Microsoft Foundry.
* **What you link first:** The organization that holds your Foundry resource. To link it, send your Anthropic account team your Foundry resource’s Azure tenant ID and the ID of the organization that creates your user profiles. Then, wait for them to confirm the link.
* **Where the ID goes:** In the `anthropic-user-profile-id` header once the link exists. Until then, a request that carries the ID of a user profile from your Claude API organization returns a `400`.

## Rules and special cases

### If you create user profiles on Claude Platform on AWS for another platform

On Claude Models on Google Cloud (Google managed) and Amazon Bedrock, you can create your user profiles in an organization on Claude Platform on AWS instead of an organization on the Claude API. However, user profiles on Claude Platform on AWS [don’t always report restrictions or bans](https://platform.claude.com/docs/en/manage-claude/user-profiles/platforms#claude-platform-on-aws).

### If you use an earlier SDK on `bedrock-runtime`

If you used the commands in [Install an SDK for accessing Bedrock](https://platform.claude.com/docs/en/build-with-claude/claude-on-amazon-bedrock-legacy#install-an-sdk-for-accessing-bedrock), you might have an earlier version. With that version, add `user_profile_id` to the request body yourself, using `extra_body` (ruby: `request_options: {extra_body: {...}}`; typescript: `body`; php: `extraBodyParams`; java: `.putAdditionalBodyProperty()`; go: `option.WithJSONSet()`; csharp: `MessageCreateParams.FromRawUnchecked()`; rust: `.extra_field()`). Leave the rest of the body as it is, because the SDK builds the URL from the body’s `model` and, if you stream, `stream: true`. In the TypeScript and C# SDKs, that option replaces the whole body, so include every field of the request along with `user_profile_id`.

### If you need to move or add a link

The Verification Portal refuses an account or project that’s already linked to another organization, and it limits how many you can link. To move one or link more, contact your Anthropic account team.

### How each platform checks the ID

Some platforms check the ID on every request. For which ones, and what they return, see [If a request returns a `400`](https://platform.claude.com/docs/en/manage-claude/user-profiles/attribute-requests#if-a-request-returns-a-400).

Claude Models on Google Cloud (Google managed) rejects a malformed ID with a `400`. So does Amazon Bedrock on the [requests that can carry a user profile ID](https://platform.claude.com/docs/en/manage-claude/user-profiles/platforms#amazon-bedrock-models). Both platforms can refuse requests for a user profile that has an open [restriction or ban](https://platform.claude.com/docs/en/manage-claude/user-profiles/manage-profiles#check-whether-anthropic-has-restricted-or-banned-a-profile). On these two platforms, a successful response doesn’t confirm that the ID matches one of your user profiles. Send only the IDs of user profiles you created, and send them only from accounts and projects you linked.