---
title: Examples of promptable and non-promptable offerings
url: https://platform.claude.com/docs/en/manage-claude/user-profiles/promptable-offerings/examples
description: Typical promptable and non-promptable offerings and similar products that get different classifications.
---

Each example here is a typical version of its product, classified with the test in [Promptable and non-promptable offerings](https://platform.claude.com/docs/en/manage-claude/user-profiles/promptable-offerings). Your product might work differently, so classify it by what your end customers can do.

## Promptable offerings

| Offering | What end customers can do | What they get back |
| ----- | ----- | ----- |
| Coding assistant | Describe any feature, fix, or script | Code and explanations |
| General-purpose assistant | Ask anything, including in an assistant built for one profession | Claude’s answers as written |
| Model gateway or resold API access | Send their own prompts | Claude’s responses, passed through |
| Agent or app builder | Write instructions for agents of their own | Whatever those agents produce |
| Open-ended drafting tool | Request a document, then direct edits to any part of it | Text on any subject they steer it to |
| Video generator | Describe any scene | A video of whatever they described |

## Non-promptable offerings

| Offering | What end customers can do | What they get back | Reason |
| ----- | ----- | ----- | ----- |
| Product descriptions | Browse a catalog | Descriptions written from your product data | Fixed output |
| Expense categorization | Submit a transaction | A category from your list | Fixed output |
| Meeting recap | Hold a meeting | A summary of the meeting | Limited instructions |
| Retail shopping assistant | Describe what they want in their own words | Matching listings from your catalog | Limited output |
| Travel search | Describe a trip in their own words | Hotels or flights from your inventory | Limited output |
| Airline support assistant | Ask a question in their own words | Answers drawn only from your flight data, policies, and their bookings | Limited output, with each answer checked against those sources before display and other requests declined |
| Fraud check | Make a purchase | “Approved” or “declined” | Limited instructions and output |

## Similar products, different classifications

Small product decisions can change the answer.

| Product | Non-promptable | Promptable |
| ----- | ----- | ----- |
| Support assistant | If it answers only from your help content and declines everything else | If end customers can also have it write code or an essay |
| Domain or company-data assistant | Only if it answers solely from sources you control, checks each reply against them, and declines everything else | If end customers can ask in their own words and get Claude’s answers as written, even when the assistant covers one field or only their company’s documents |
| Meeting recap | If only you write the instructions, and end customers can’t add to or change them | If end customers can get open-ended output by tailoring the instructions in their own words, prompting edits to the recap, or opening a chat |
| Shopping assistant | If it returns catalog listings | If it returns Claude’s unrestricted replies alongside catalog listings |
| Document or podcast summarizer | If it summarizes whatever the end customer links to and nothing else | If an end customer can put instructions in the file or episode, and Claude follows them |

## More reference

<CardGroup cols={2}>
  <Card title="Guardrails that make an offering non-promptable" icon="shield" href="https://platform.claude.com/docs/en/manage-claude/user-profiles/promptable-offerings/guardrails">
    Enforce the limits of a non-promptable offering.
  </Card>
</CardGroup>

## Related topics

<CardGroup cols={2}>
  <Card title="Requirements for promptable and non-promptable offerings" icon="list" href="https://platform.claude.com/docs/en/manage-claude/user-profiles/promptable-offerings/requirements">
    What each classification requires.
  </Card>
</CardGroup>